# Give Claude access to your tools
Source: https://claude.com/docs/claude-tag/admins/add-connections

Add connectors so Claude Tag acts in your tools with its own credentials. Covers service accounts, bundles, allowed websites, domain entries, and plugins.

> [!TIP]
>
> Claude starts delivering work before you connect anything. On Slack content alone, it can [catch a team up on a channel or thread](/docs/claude-tag/users/use-cases/catch-up), [triage a request channel](/docs/claude-tag/users/use-cases/triage-requests), [turn a discussion into a doc](/docs/claude-tag/users/use-cases/create-artifacts), and [track a project from channel history](/docs/claude-tag/users/use-cases/track-projects).

A connector gives Claude its own credential for one of your tools, like a Datadog API key or a warehouse service account, so Claude can act in that tool from Slack channels. This page is for the admins who add connectors and decide where they apply. To let Claude act as a member with that member's own claude.ai connectors, see [Personal connectors](/docs/claude-tag/concepts/personal-connectors) instead.

Adding connectors and bundles requires the **Owner** role or the [**Claude Tag Admin** permission](/docs/claude-tag/admins/restrict-access#delegate-claude-tag-administration) in your Claude organization. You manage both in [**Organization settings > Claude Tag**](https://claude.ai/admin-settings/claude-tag), under **Claude's access**, which appears once the **Enable Claude Tag in Slack** switch is on.

Connectors belong to the [agent identity](/docs/claude-tag/concepts/agent-identity), not to any person. Personal claude.ai connectors apply in one-to-one DMs. Claude can also [use a member's own connectors in a channel](/docs/claude-tag/concepts/personal-connectors) for that member's own tasks, after the member allows it.

## Decide what to connect

Six categories cover most of the work teams give Claude. Any service with an HTTP API can be added; start with the categories that match what your teams already do.

Read-only connectors are most useful in combination: an answer that joins the ticket, the deploy, and the error rate needs all three systems connected.

| Connect | Examples | Recommended access | What it adds |
| :- | :- | :- | :- |
| Knowledge and docs | Google Drive, [Notion](/docs/claude-tag/admins/connections/notion), [Confluence](/docs/claude-tag/admins/connections/atlassian) | Read | Answers grounded in design docs, runbooks, and prior decisions |
| Code | GitHub, [GitLab](/docs/claude-tag/admins/connections/gitlab) | Read and write | On GitHub, branches, pull requests, review, and CI follow-up through the [Claude GitHub App](/docs/claude-tag/admins/configure-github). On GitLab, issues, merge request comments, and pipeline checks through its API |
| Data warehouse | BigQuery, [Snowflake](/docs/claude-tag/admins/connections/snowflake), Redshift | Read | Data questions answered with charts in the thread; recurring reports |
| Monitoring | [Sentry](/docs/claude-tag/admins/connections/sentry), [Datadog](/docs/claude-tag/admins/connections/datadog), [PagerDuty](/docs/claude-tag/admins/connections/pagerduty) | Read | Logs, metrics, and errors for debugging and incident work |
| Issue tracking | [Linear](/docs/claude-tag/admins/connections/linear), [Asana](/docs/claude-tag/admins/connections/asana), [Jira](/docs/claude-tag/admins/connections/atlassian) | Read and write | File tickets and post status updates where work lives |
| Go-to-market | [HubSpot](/docs/claude-tag/admins/connections/hubspot), [Gong](/docs/claude-tag/admins/connections/gong), [Salesforce](/docs/claude-tag/admins/connections/salesforce) | Read | Pipeline and customer state for account questions |

Per-service instructions, with the credential fields and allowed-websites values, are in the [connection guides](/docs/claude-tag/admins/connections/overview).

### Create a dedicated account per service

> [!WARNING]
>
> The credential you connect is Claude's account in that tool, not yours. Anyone in a channel where the connector applies can use it through Claude, so connect a dedicated identity you control rather than your personal login.

For each tool, create that identity specifically for the agent rather than reusing a shared bot key. The pattern depends on the service.

| Service type | Recommended pattern |
| :- | :- |
| Google Workspace (Drive, Calendar, Docs) | Create a virtual user like `claude@yourcompany.example.com` and share the folders and calendars it needs. If using a GCP service-account key with domain-wide delegation, restrict the delegation to that single subject and the minimum OAuth scopes; DWD can otherwise impersonate any user in your domain. |
| SaaS with native service accounts (Datadog, Snowflake, Sentry) | Create a service account in that tool's admin, scope it to the project or read-only role, and use its API key |
| SaaS without service accounts (Linear, Asana) | Create a dedicated user seat for the agent and use a personal access token from that seat |
| Cloud APIs (AWS, GCP) | Create a dedicated IAM principal with the narrowest policy that covers the work |

A dedicated account keeps the agent's activity separately auditable in each tool's logs and lets you revoke its access without touching anyone else's. Grant read-only wherever the categories above say read; Claude can never exceed what the key allows.

If the person who administers a service isn't you, [send them a setup link](#send-a-setup-link-to-another-admin), or send them this:

```text wrap theme={null}
Please create a service account in [service] for our Claude agent, scoped to [read-only / the specific project], and send me the credential through [your secrets channel]. It will be used by an org-managed agent, with the credential injected at a network proxy outside the agent's sandbox. Details: https://claude.com/docs/claude-tag/admins/add-connections
```

### Limit access to specific resources

A connector has no setting for which pages, folders, or projects Claude can reach inside a tool. The connector's reach is whatever the connected account can access in that tool. To narrow Claude to a subset, narrow the account:

* **Confluence or another wiki:** give the service account read access to only the spaces or pages Claude should see
* **Google Drive:** share only the relevant folders with the dedicated Google account; see [Google Workspace](/docs/claude-tag/admins/connections/google)
* **Project or ticket trackers:** add the service account to only the projects it needs

The host, path, and method restrictions on a credential control which API endpoints Claude can call, not which records those endpoints return. Use them alongside account-level scoping, not instead of it.

For a shared or external channel, put the narrowed credential in its own [bundle](#create-a-bundle) and add only that channel under the bundle's **Where it applies**, so the credential is unavailable elsewhere.

## Add a connector

The first credential you add for a service from the **Claude's connectors** tab is on in every workspace and channel as soon as you save it. You can give it narrower reach:

* **One workspace or channel from the start**: [connect it from that place's page](#connect-a-service-for-one-workspace-or-channel) instead.
* **Some channels**: add it from the **Claude's connectors** tab, then [restrict it on its page](#restrict-a-connector-to-some-channels).
* **Off everywhere until you choose where it applies**: add it to a new [bundle](#create-a-bundle) instead.

If the service, or a custom connector's host, is already on the **Claude's connectors** tab, the new credential starts off everywhere until you choose where it applies.

**1. Open Claude's connectors**

Go to [**Organization settings > Claude Tag**](https://claude.ai/admin-settings/claude-tag). Under **Claude's access**, select the **Claude's connectors** tab and click **Add**.

**2. Pick the service**

In the **Add a connector** dialog, search for the service and select it. A service Claude already holds a credential for shows **Connected**. For GitHub, see [Configure GitHub access](/docs/claude-tag/admins/configure-github). For a service that isn't listed, select **Custom connector** at the bottom of the list; see [Connect a service that isn't in the list](#connect-a-service-that-isn%E2%80%99t-in-the-list).

For a service that offers a sign-in as well as a key, such as Amplitude, the dialog then shows **How Claude authenticates**. Leave **Paste an API key** selected, or select the sign-in option, such as **Sign in to Amplitude as Claude**, and click **Continue to** *service*.

**3. Enter the credential**

In the connect form, enter the credential from the service's [dedicated account](#create-a-dedicated-account-per-service). On the form's **Advanced** tab, check the hosts under **Allowed websites** (see [Set allowed websites](#set-allowed-websites)), then click **Connect**.

If you chose the sign-in option, click the form's sign-in button, such as **Sign in with Amplitude**, and sign in with an account made for Claude.

After you click **Connect**, the connector's page opens. The line under the new credential's name in the **Access from** table reads **On for all of Slack.** when the credential applies everywhere, or **Not assigned yet. Choose where Claude can use it.** when it waits for you to pick its places under **Assign access**.

### Connect a service for one workspace or channel

To connect a service that applies in one workspace or channel only, start from that place's page instead of the **Claude's connectors** tab.

**1. Open the place's page**

Go to [**Organization settings > Claude Tag**](https://claude.ai/admin-settings/claude-tag). Under **Claude's access**, select the **Channels** tab and open the workspace's or channel's page.

**2. Pick the service**

On that page, click **Add** under **Claude's access** and select **Connector**. On the dialog's **Connectors** tab, select the service under **Connect new**, or select **Custom connector** there for a service that isn't listed, and click **Continue**.

**3. Enter the credential**

In the connect form, enter the credential from the service's [dedicated account](#create-a-dedicated-account-per-service) and click **Connect**.

The credential is added only to that workspace or channel, and a workspace's credential reaches every channel in it. To use it in more places, pick it in each place's row under **Assign access** on the connector's page, selecting **Add place** for a place that isn't listed.

### Set allowed websites

List the hosts a credential may be sent to under **Allowed websites** in the connect form. A wildcard works only as the leftmost label, like `*.example.com`. It covers subdomains at any depth but not `example.com` itself. You can't enter `*` alone here. A credential is always limited to specific hosts. To let Claude reach any host through [Agent Proxy](/docs/claude-tag/concepts/agent-identity#agent-proxy) without a credential, see [Allow all hosts](#allow-all-hosts).

> [!NOTE]
>
> You can't save a connector whose **Allowed websites** include an `anthropic.com`, `claude.ai`, or `claude.com` host, such as `api.anthropic.com`.

Check the host against your account's region before saving. Some services fill a default host that may not match your account's region; a Datadog key, for example, only works against your account's Datadog site, like `api.datadoghq.com` or `api.datadoghq.eu`.

Where the connect form has a **Test connection** button, the test can check the service's default host rather than the one you entered, so a key for a regional or self-hosted instance can fail the test and still work. Replace the prefilled host with your service's API host rather than adding yours alongside it. You can save the connector even if the test fails, and the credential is sent only to the hosts you listed.

To change a credential's name or hosts after saving, open the **⋮** menu on its row in the connector page's **Access from** table and select **Edit**. Where the **Edit connection** dialog lets you change the hosts, the field is labeled **Allowed hosts**.

### Send a setup link to another admin

When someone else holds a service's secret, send them a setup link instead of collecting the secret yourself. In the service's connect form, click **Copy setup link for another admin**. Whoever opens the link signs in to your Claude organization and submits the credential there. They don't need an admin role.

> [!NOTE]
>
> Setup links work for the Bearer and Basic credential types and can't carry path prefixes. For other types, or when the credential has path prefixes, the button is unavailable. To limit a credential a teammate submits through a setup link to specific paths, [restrict it by path](#restrict-by-path-or-method) after you approve it.

After the teammate submits the credential, it waits for your approval. Go to the [**Requests** tab](https://claude.ai/admin-settings/notifications?tab=requests) in admin settings on claude.ai, under **Notifications** or the bell at the top. In Enterprise organizations that have **Home**, the tab is under **Home**. Click **Review** on the **Approval needed** row, then click **Approve** or **Reject**. The credential becomes active only after you approve it.

A link that hasn't been used yet is listed in one of two places:

* **If the service already has a connector page**: the link shows there as a row in **Access from** that reads **Setup link waiting for a teammate**, or **Setup link expired** once it lapses
* **If no connector covers the service yet**: the link is listed on the **Claude's connectors** tab, under **Setup links waiting for a teammate**

In both places, the row's **⋮** menu has **Revoke link**, and **Copy link for another admin** until the link expires.

### Claude Tag connectors vs personal claude.ai connectors

The **Add a connector** dialog lists services Claude can hold its own credential for, not the connectors your organization or its members have set up on claude.ai. A Claude Tag connector authenticates the agent, not a person; a connector on someone's personal claude.ai account doesn't appear there. For Google services, use a service-account key or sign in with an account made for Claude, both of which give the agent one credential with access to the data the channel needs. Personal connectors keep working in [DMs](/docs/claude-tag/concepts/agent-identity#direct-message-channels).

## Change an existing connector

You change where a connector applies, and which credentials it holds, on the connector's page. To open it, go to [**Organization settings > Claude Tag**](https://claude.ai/admin-settings/claude-tag), select the **Claude's connectors** tab under **Claude's access**, and select the connector. On that page, **Assign access** lists where Claude can use the connector, and the **Access from** table lists each credential Claude holds for the service.

### Restrict a connector to some channels

For a connector you added from the **Claude's connectors** tab, the **Slack** row under **Assign access** holds its first credential in the **Access** column, so every workspace and channel has it.

When a bundle holds the connector's credential along with other access, such as other connectors, **Assign access** can't add that credential to a place or take it off one. If **Assign access** refuses a credential with "This credential was added for one place only", that credential stays where it is. To use the service in another place, connect it again there, as [Use a different credential in one workspace or channel](#use-a-different-credential-in-one-workspace-or-channel) describes.

**1. Open the connector's page**

Go to [**Organization settings > Claude Tag**](https://claude.ai/admin-settings/claude-tag). Under **Claude's access**, select the **Claude's connectors** tab, then select the connector to open its page.

**2. Take the credential off the Slack row**

Under **Assign access**, open the picker in the **Access** column of the **Slack** row and clear the credential's checkbox.

**3. Add each place that keeps the connector**

Click **Add place** and choose the workspace or channel under **Where**. The dialog fills in one of the connector's credentials under **Credential**, which you can change if the connector holds more than one. Click **Add**, and repeat for each place that should keep the connector. A workspace you add also covers every channel in it.

**4. Save**

Click **Save changes**.

Each row's **Access** picker lists the connector's own credentials first, then each bundle on the **Bundles** tab that holds one of its credentials. Selecting a bundle there attaches that bundle at the place, along with everything else the bundle holds.

### Manage a connector's credentials

A connector's credentials are listed in the **Access from** table on its page, which you open by selecting the connector on the **Claude's connectors** tab.

* **Edit, rotate, or remove a credential**: open the row's **⋮** menu and select **Edit**, **Rotate secret** where the credential type supports it, or **Remove credential**
* **Add a second credential for the same service**: open the **⋮** menu at the top of the connector's page and select **Add credential**. A second credential is off everywhere until you choose where Claude may use it under **Assign access**.
* **Remove the connector and all its credentials**: select **Remove connector** from the menu at the top of its page. If a bundle holds one of its credentials, delete that credential on the bundle's page first.

The table's **Set by** column reads **Here** for a credential added directly, or names the bundle for a credential that a bundle on the **Bundles** tab holds. A credential whose **Set by** column names a bundle has no **Remove credential**; remove it on that bundle's page instead.

### Use a different credential in one workspace or channel

To give one workspace or channel its own credential for a service Claude already holds a credential for, start from that place's page and follow [Connect a service for one workspace or channel](#connect-a-service-for-one-workspace-or-channel). Under **Connect new**, the service shows **Connect a different** *service* **credential** under its name.

* **If the place has its own credential for that service**: the new one replaces it
* **If the place inherits the service**: Claude uses the new credential there instead of the one it inherits from its workspace or from **Slack**

Where the credential can't be changed at that place, such as when a channel rule brings the service there, the row is unavailable and says why.

If you send a [setup link](#send-a-setup-link-to-another-admin) from the connect form for a custom connector or for a credential that replaces one, the place doesn't switch on its own. Once the link is used, pick the new credential for the place under **Assign access** on the connector's page.

### Restrict by path or method

After you save a credential, you can narrow it further than its allowed websites. Select **Edit** from the **⋮** menu on its row in the connector page's **Access from** table. Where the credential has an allow rule, the **Edit connection** dialog lets you restrict it by HTTP method and path, for example to allow `GET` but not `DELETE`.

To narrow a credential before any channel can use it, add the connector to a new [bundle](#create-a-bundle), select **Edit** from the menu on its row under **What's in it**, and add the bundle's places last.

Agent Proxy starts applying an edit to a credential or a domain entry within about a minute after you save it, in existing threads as well as new ones. It checks the channel's credentials and domain entries first, then the workspace's, then the organization's, and within each by priority. A request that matches no credential, no domain entry, and nothing in the environment's network access is blocked, apart from [GitHub API requests and git operations](/docs/claude-tag/concepts/security-and-data#network-egress), which a separate GitHub proxy handles. In an Anthropic-hosted environment, private IP ranges and cloud metadata endpoints stay blocked regardless.

## Create a bundle

A [bundle](/docs/claude-tag/concepts/glossary#access-bundle) is a named set of connectors, repositories, domain entries, plugins, and instructions that Claude takes on wherever the bundle applies. Use one to give a group of channels the same access, and to add a connector to only some channels from the start.

**1. Create the bundle**

Go to [**Organization settings > Claude Tag**](https://claude.ai/admin-settings/claude-tag). Under **Claude's access**, select the **Bundles** tab and click **Add**. In the **Create a bundle** dialog, enter a **Name** and an optional **Description**, pick a **Color** and **Icon**, and click **Create**. The bundle's page opens.

**2. Add what's in it**

Under **What's in it**, click **Add** and choose **Connector**, **Repository**, **Domain**, or **Plugin**. Each item saves as soon as you add it. A connector added here applies only where the bundle applies.

**3. Choose where it applies**

Under **Where it applies**, turn on the switch in the **Slack** row to apply the bundle in every workspace and channel, or in a workspace's row to apply it in that workspace. For a channel, click **Add place**, choose the channel under **Where**, and click **Add**. Then click **Save changes**. A bundle applies nowhere until you turn on a row or add a place.

To add an existing bundle from a workspace or channel instead, open that place's page from the **Channels** tab, click **Add** under **Claude's access**, and select **Bundle**. [Attach bundles to workspaces and channels](/docs/claude-tag/admins/attach-to-scope) covers channel rules and how bundles combine.

Name a bundle after what it grants, since the name is what you'll read when deciding which bundles to add to a channel: `data-readonly`, `github-write`, `monitoring`, `gtm-tools`. A capability name stays meaningful when the same bundle serves several teams; a team name (`devprod-team`) works when one team's full access is the unit you'll reuse.

Use the bundle's **Instructions** section for guidance that should travel with its connectors; use [workspace or channel instructions](/docs/claude-tag/admins/attach-to-scope#add-custom-instructions) for guidance tied to a place.

### Why create more than one bundle

Multiple bundles let you grant access by capability and compose it per channel. For example, with separate `data-readonly`, `github-write`, and `monitoring` bundles, `#platform-eng` gets all three, `#gtm-analytics` gets only `data-readonly`, and `#incidents` gets `monitoring` plus `github-write`. Each credential is defined once, so rotating a Datadog key means editing one bundle without touching the others.

A connector you add under a bundle's **What's in it** gets a new credential that belongs to that bundle. You can't pick a credential you already added on the **Claude's connectors** tab or in another bundle. To use one credential in several places, set it up in one of these ways:

* **In a bundle of its own**: add the connector to a bundle that holds nothing else, then add each place that needs the service under that bundle's **Where it applies**.
* **On the Claude's connectors tab**: [add the connector](#add-a-connector) there. A service's first credential is on in every workspace and channel as soon as you save it, so [choose its places under **Assign access**](#restrict-a-connector-to-some-channels) on the connector's page right after you save.

## Connect a service that isn't in the list

The **Add a connector** list covers common services, not the full set Claude can connect to. Any app with an API can be connected. In the **Add a connector** dialog, select **Custom connector** at the bottom of the list. See the [custom connector guide](/docs/claude-tag/admins/connections/custom) for the form fields, credential types, and how to add a custom MCP server.

For a custom connector, choose the **Credential type** that matches how the service authenticates:

| Credential type | Use for |
| :- | :- |
| Bearer | API keys and OAuth bearer tokens. Most SaaS REST APIs. |
| Basic | HTTP Basic authentication. |
| Body parameter | A token the API expects in the request body or query string instead of a header. |
| AWS SigV4 | Signed requests to AWS service endpoints with an access key pair. |
| GCP access token (with Service Account Key) | Google Cloud APIs via a service-account JSON key. Google Workspace services like Drive and Calendar also use this; see [the Google guide](/docs/claude-tag/admins/connections/google). |
| GCP IAP (with Service Account Key) | Google Cloud services behind Identity-Aware Proxy. |
| OAuth 2.0 JWT bearer | Server-to-server OAuth. |
| OAuth 2.0 client credentials | Server-to-server OAuth. Salesforce uses this. |
| MCP Connector | Sign in once as an admin; the agent acts as that account. The picker offers a fixed set of providers plus the [remote MCP connectors](/docs/connectors/custom/add-unlisted) your organization has added on claude.ai, which can use [fixed headers](/docs/claude-tag/admins/connections/custom#connect-an-mcp-server-with-a-sign-in-or-fixed-headers) instead of a sign-in. The **MCP Connector** type can't connect other OAuth APIs. |

For GitHub repositories, use the Claude GitHub App at [Configure GitHub access](/docs/claude-tag/admins/configure-github) rather than a credential from this table.

Credentials are injected at the network boundary by Agent Proxy, outside the sandbox. A request to a host you haven't allowed is blocked, not sent. See [how Agent Proxy works](/docs/claude-tag/concepts/agent-identity#agent-proxy).

You can also add connectors from a channel's [Configure page](/docs/claude-tag/users/good-habits#configure-claude-for-a-channel). The option to add one appears there only for people who can manage Claude's setup for that channel or for the whole organization. [Channel managers](/docs/claude-tag/admins/restrict-access#delegate-channel-setup-to-channel-managers) can manage setup for their assigned channels. Other channel members see the channel's connectors on the Configure page but can't add one.

## Allow a host without a credential

Claude does channel work in an isolated [sandbox](/docs/claude-tag/concepts/agent-identity#channel-sessions). A network request is traffic that sandbox sends to a host, such as an API call, a `curl` fetch, or a package install. Before Claude can make one from a channel, the destination host has to be allowed by one of three settings, the allow layers:

* **A domain entry**: a hostname added to a bundle that applies to the channel. Requests to it pass with no credential attached; see [Add a domain](#add-a-domain).
* **A [connector](#add-a-connector)**: a credential that applies to the channel. Requests matching its [allowed websites](#set-allowed-websites) pass with that credential attached, unless a domain entry takes priority, [as one can over a federated connection](/docs/claude-tag/admins/federated-access/troubleshooting#requests-from-claude-arrive-with-no-token).
* **The channel's [environment](/docs/claude-tag/concepts/glossary#environment)**: the compute configuration the channel's sessions run in, which carries its own network access setting, starting at the **Limited access** level that covers common package registries. Requests to hosts it allows pass with no credential; see [Broad web access through the environment](#broad-web-access-through-the-environment).

In an Anthropic-hosted environment, a host that none of these allows stays unreachable. Apart from [a few cases](https://code.claude.com/docs/en/self-hosted-agent-proxy#path-of-a-session%E2%80%99s-request-through-the-agent-proxy), such as the [Anthropic hosts allowed by default](https://code.claude.com/docs/en/self-hosted-agent-proxy-reference#anthropic-hosts-allowed-by-default), a [self-hosted Agent Proxy](/docs/claude-tag/concepts/security-and-data#what-a-self-hosted-agent-proxy-sends-to-anthropic) refuses a request to a host that no domain entry or connector allows.

When more than one bundle applies to a channel, the entries of all of them apply. Web search is governed by none of these settings, because searching happens on Anthropic's servers rather than in the sandbox. See [Web search vs. network requests](#web-search-vs-network-requests).

In an Anthropic-hosted environment, these requests follow other rules:

* **GitHub API requests and git operations**: they go through a separate GitHub proxy, so none of these settings govern them. That proxy limits them to the repositories you [granted to the channel](/docs/claude-tag/admins/configure-github#grant-repository-access), except that git may still be able to clone public repositories you didn't grant. For sessions behind a self-hosted Agent Proxy, check the [git and GitHub limits](https://code.claude.com/docs/en/self-hosted-agent-proxy-deploy#git-and-github-limits-behind-a-self-hosted-agent-proxy).
* **Pages Claude opens with its built-in [fetch tool](/docs/claude-tag/concepts/agent-identity#web-search-vs-network-requests)**: they follow the [environment's network access setting](#broad-web-access-through-the-environment). Domain entries and connectors apply to requests that go through [Agent Proxy](/docs/claude-tag/concepts/agent-identity#agent-proxy), not to these pages.

### Add a domain

A domain entry allowlists one hostname for every channel a bundle applies to. After you add it, [Agent Proxy](/docs/claude-tag/concepts/agent-identity#agent-proxy) forwards the requests it receives that the entry allows, and the entry attaches no credential to them.

Open the bundle's page from the **Bundles** tab under **Claude's access** in [**Organization settings > Claude Tag**](https://claude.ai/admin-settings/claude-tag). Under **What's in it**, click **Add** and choose **Domain**. To add the domain for one workspace or channel instead, open that place's page from the **Channels** tab, click **Add** under **Claude's access**, and select **Domain**. Fill in the **Add a domain** dialog and click **Add**:

* **Domain**: the hostname to allow; a wildcard is allowed as the leftmost label, like `*.example.com`, and covers subdomains at any depth but not `example.com` itself
* **Ports**: `443` unless the service listens on another port
* **Advanced**: the HTTP methods the entry allows, **Read-only** (`GET`, `HEAD`, and `OPTIONS`) unless you change it. Select **All methods** or **Custom** for a host that needs other methods, such as the `POST` requests an MCP server or `git clone` sends. To allow only some paths, enter regular expressions such as `^/api/` under **Path patterns (optional)**

For example, to let Claude check a vendor's status API at `status.example.org`, enter `status.example.org` in the **Domain** field and leave the other fields as they are.

Typical entries are hosts the work calls without a key, such as a public API. In an Anthropic-hosted environment, common package registries are usually already reachable through the [environment's **Limited access** default](#broad-web-access-through-the-environment). A host that needs a credential belongs in a [connector](#add-a-connector) instead. Leave out hosts that a [federated connection](/docs/claude-tag/admins/federated-access/overview) covers, because the entry can make Claude's requests [go out with no token](/docs/claude-tag/admins/federated-access/troubleshooting#requests-from-claude-arrive-with-no-token). Entries appear under **What's in it** with the type **Domain**, and each entry's menu has **Edit** and **Remove**.

#### Allow a host that Claude reports as blocked

You don't have to predict the full list of hosts up front. When [Agent Proxy](/docs/claude-tag/concepts/agent-identity#agent-proxy) blocks a request because nothing allows the host, Claude says so in the thread and names the host. [Add that host as a domain](#add-a-domain) and retry.

In an Anthropic-hosted environment, the message "blocked by the network egress proxy" comes from Claude's built-in [fetch tool](/docs/claude-tag/concepts/agent-identity#web-search-vs-network-requests), and a domain entry doesn't clear it. For that message, give the channel an [environment that allows the host](#broad-web-access-through-the-environment).

#### Check a domain entry when the host stays blocked

If a host has a domain entry and Claude still reports it blocked, check these conditions in order:

* **The request didn't come from Claude's fetch tool.** Ask Claude in the thread how it tried to reach the host. In an Anthropic-hosted environment, pages Claude opens with its built-in [fetch tool](/docs/claude-tag/concepts/agent-identity#web-search-vs-network-requests) follow the [environment's network access setting](#broad-web-access-through-the-environment).
* **The bundle applies to the channel.** The bundle's **Where it applies** list must include the channel, its workspace, a channel group that matches it, or **Slack**; see [Attach bundles to workspaces and channels](/docs/claude-tag/admins/attach-to-scope).
* **The entry matches the exact host.** A wildcard like `*.example.com` doesn't cover `example.com` itself, and `www.example.com` and `example.com` are different hosts.
* **The request didn't move to another host.** If the page redirects, or loads from a CDN or a sign-in host, allow that host too; Claude names the host it was blocked on.
* **The port is listed.** Needed only when the service listens on something other than 443.
* **No blocked domain covers the request.** Look for entries with a **Blocked** badge in the bundles that apply to the channel. See [Allowed and blocked domains](/docs/claude-tag/admins/attach-to-scope#allowed-and-blocked-domains) for when a block wins.
* **The method is allowed.** A **Read-only** entry doesn't allow `POST`, `PUT`, `PATCH`, or `DELETE` requests to the host.
* **A minute has passed since you saved the entry.** Agent Proxy picks up a new entry within about a minute, in existing threads as well as new ones, so retry in the same thread after a short wait.
* **The bundle applied before the thread started.** A bundle added to a channel after a thread started isn't guaranteed to reach that thread, so start a fresh thread to use its entries.
* **The request came from a channel, not a DM.** A bundle added to a channel doesn't apply in DMs.

> [!NOTE]
>
> [Agent Proxy](/docs/claude-tag/concepts/agent-identity#agent-proxy) carries only HTTP and HTTPS. A protocol that isn't HTTP, such as SSH, can't cross the proxy, so a domain entry doesn't make a host reachable over SSH.

### Block a domain

Block a domain to stop requests that a channel's sandbox sends through [Agent Proxy](/docs/claude-tag/concepts/agent-identity#agent-proxy) to a host that the channel could otherwise reach. For example, you can allow `*.example.com` and block `uploads.example.com` in the same bundle. In an Anthropic-hosted environment, GitHub API requests and git operations aren't affected, because they go through a separate GitHub proxy. For sessions behind a [self-hosted Agent Proxy](/docs/claude-tag/concepts/security-and-data#what-a-self-hosted-agent-proxy-sends-to-anthropic), check the [limits of blocking GitHub hosts](https://code.claude.com/docs/en/self-hosted-agent-proxy-deploy#limits-of-blocking-github-hosts-at-the-agent-proxy).

> [!NOTE]
>
> In an Anthropic-hosted environment, pages Claude opens with its [fetch tool](/docs/claude-tag/concepts/agent-identity#web-search-vs-network-requests) follow the [environment's network access setting](#broad-web-access-through-the-environment), and a block doesn't apply to them. To keep that tool from opening a blocked host in new sessions, give the [environment the channel's sessions use](/docs/claude-tag/admins/customize#which-environment-a-channel%E2%80%99s-sessions-use) a network access level below **Full access** that leaves the host out.

Open the bundle's page from the **Bundles** tab under **Claude's access** in [**Organization settings > Claude Tag**](https://claude.ai/admin-settings/claude-tag). Under **What's in it**, click **Add** and choose **Domain**. Select **Block**, fill in the fields, and click **Block domain**:

* **Domain**: the hostname to block. A wildcard such as `*.example.com` covers subdomains but not `example.com` itself
* **Ports (optional)**: the ports to block. Leave the field empty to block every port
* **Advanced**: the HTTP methods and paths to block. A new block covers all of them. To block only some paths, enter regular expressions such as `^/api/npm/` under **Path patterns (optional)**. Blocking the whole host is more dependable than matching paths, so leave the **Path patterns (optional)** field empty when you can

The entry appears under **What's in it** with a **Blocked** badge.

To block a domain for one workspace or channel, add the block to a bundle that applies only there. If another bundle allows the same host, see [Allowed and blocked domains](/docs/claude-tag/admins/attach-to-scope#allowed-and-blocked-domains) for which entry wins.

#### Requests a blocked domain covers

In an Anthropic-hosted environment, a block applies when Claude runs a command such as `curl` in the sandbox and that command sends a request through [Agent Proxy](/docs/claude-tag/concepts/agent-identity#agent-proxy). It covers those requests in the [channels the bundle applies to](/docs/claude-tag/admins/attach-to-scope#choose-where-a-bundle-applies) while Claude works under [its own identity](/docs/claude-tag/concepts/agent-identity#agent-access). A block doesn't cover every request. For example, blocks don't govern [web search](#web-search-vs-network-requests). For stronger control over a host, also leave it out of the [environment's network access setting](#broad-web-access-through-the-environment).

### Broad web access through the environment

Domain entries allow hosts one at a time. For a channel whose work needs more of the web, the environment setting grants broader access. An [environment](/docs/claude-tag/concepts/glossary#environment) is the sandboxed compute configuration the channel's sessions run in, and it carries its own network access setting. In an Anthropic-hosted environment, pages Claude opens with its built-in [fetch tool](/docs/claude-tag/concepts/agent-identity#web-search-vs-network-requests) follow that setting.

A new environment's network access level is **Limited access**, which allows a [documented set of package registries and developer hosts](https://code.claude.com/docs/en/cloud-environments#default-allowed-domains). A channel can already reach hosts like `pypi.org` and `registry.npmjs.org` with no domain entry.

> [!NOTE]
>
> Where Claude runs with [channel-only access](/docs/claude-tag/admins/restrict-access#how-channel-only-works), such as in a [Slack Connect channel](/docs/claude-tag/admins/restrict-access#what-access-claude-has-in-a-slack-connect-channel), the environment you set on a scope doesn't apply.

To give a workspace or channel broader access, create an organization-shared environment with a more permissive level. A session runs on one environment, so copy what the work still needs, such as the setup script and environment variables, from the current environment into the new one. Then set the new environment on that place's page, under **Advanced > Sessions > Environment**, as described in [Configure the environment for a scope](/docs/claude-tag/admins/customize#configure-the-environment-for-a-scope). Choose the new environment's network access by what the work needs to reach:

* **Any domain**: select **Full**, which the environment list shows as **Full access**. See [Network access in the Claude Code docs](https://code.claude.com/docs/en/cloud-environments#network-access) for the other levels.
* **Specific hosts**: [list the hosts](https://code.claude.com/docs/en/cloud-environments#allow-specific-domains) in the new environment's network access setting.

Environment changes reach new threads, and a change to an existing environment reaches [every channel that runs on it](/docs/claude-tag/admins/customize#which-environment-a-channel%E2%80%99s-sessions-use).

### Allow all hosts

To allow every host for requests that go through [Agent Proxy](/docs/claude-tag/concepts/agent-identity#agent-proxy), enter `*` alone as the **Domain** in the **Add a domain** dialog. A `*` entry needs ports assigned. It admits requests to any host on those ports that use a method the entry allows, with no credential attached. A new entry is **Read-only** until you select **All methods** or **Custom** under **Advanced**, as [Add a domain](#add-a-domain) describes.

With `*` active:

* Requests the entry allows, to hosts that no connector covers, go through with no credential attached.
* Requests to a federated connection's hosts [can also go through with no credential](/docs/claude-tag/admins/federated-access/troubleshooting#requests-from-claude-arrive-with-no-token).
* A `*` entry never carries a credential, and a connector's credential still travels only to its [allowed websites](#set-allowed-websites).
* Private and internal network addresses and cloud metadata endpoints remain blocked in an Anthropic-hosted environment.
* A [self-hosted Agent Proxy](https://code.claude.com/docs/en/self-hosted-agent-proxy-reference#cloud-services-and-refused-address-ranges) refuses session requests to link-local and known cloud metadata addresses, and connects to private address ranges. Before you add `*` for sessions behind that proxy, see [Hosts that sessions reach through the self-hosted Agent Proxy](https://code.claude.com/docs/en/self-hosted-agent-proxy-setup#hosts-that-sessions-reach-through-the-agent-proxy).

### Web search vs. network requests

Web search needs no domain entry, connector, or environment setting. It's [Anthropic's built-in web search tool](https://platform.claude.com/docs/en/agents-and-tools/tool-use/web-search-tool), and the searching happens on Anthropic's servers rather than in the channel's sandbox, so no allow layer applies.

Opening a page isn't part of the search. A search returns content from the pages it matches, which Claude reads and cites. Fetching a URL from the sandbox is a network request, and the host has to be allowed. Claude can answer from a page that search surfaced yet report that it can't open the same link.

If the work needs Claude to open and read pages rather than answer from search results, allow the hosts that serve those pages. In an Anthropic-hosted environment, give the channel an [environment that allows the hosts](#broad-web-access-through-the-environment). You can also check [which settings apply to pages Claude opens with its built-in fetch tool](/docs/claude-tag/concepts/agent-identity#web-search-vs-network-requests).

## Attach plugins

A plugin is a packaged set of skills: reusable instructions for working with a specific tool or following a specific process. Add a plugin wherever its connector applies, so the credential arrives with directions for using it.

A Datadog API key, for example, makes the API reachable, and a Datadog plugin tells Claude which endpoints answer which questions. Sessions in the channels where you add a plugin pick it up automatically.

Where you add a plugin decides where it applies:

* **All of Slack**: under **Claude's access**, select the **Skills and plugins** tab, click **Add**, pick the plugin or skill, and click **Add**. To limit it afterward, open its page from the same tab and use **Assign access**.
* **Wherever a bundle applies**: on the bundle's page, under **What's in it**, click **Add** and choose **Plugin**.
* **One workspace or channel**: on that place's page, under **Claude's access**, click **Add** and select **Plugin** or **Skill**, then pick the plugin or skill in the dialog and click **Add**. The dialog lists the plugins and skills already on the **Skills and plugins** tab. An Owner can also search the rest of your organization's library from the dialog, and so can a [Claude Tag admin](/docs/claude-tag/admins/restrict-access#delegate-claude-tag-administration) whose [custom role](https://claude.ai/admin-settings/roles) sets **Libraries** to **Can view** or **Can manage**. Enter the plugin's or skill's name in the search box and look under **More from your organization's library**.
* **Along with a connector**: when a connect form shows a checkbox to include the service's plugin, leave it selected to add that plugin with the credential.
* **By a channel member**: a member can ask Claude to add a plugin available to your organization, in the channel or from the channel's [Configure page](/docs/claude-tag/users/good-habits#configure-claude-for-a-channel), unless **Channel member edits** is set to **Block**; see [Restrict who can set channel instructions](/docs/claude-tag/admins/attach-to-scope#restrict-who-can-set-channel-instructions). Claude proposes the change and adds the plugin only after someone in that channel selects **Confirm**.

Anthropic provides plugins for common tools and processes, and you can add your own from a [skills repository](/docs/claude-tag/admins/skills-repo). To give Claude organization-wide skills, package them as a plugin. Adding a plugin to your organization's library on claude.ai makes it available to Claude, not active; it takes effect only where you add it in one of the ways above.

Adding or removing plugins and skills applies to new threads only. A thread already running keeps the set it began with; start a fresh thread to pick up changes. See [What survives between replies](/docs/claude-tag/concepts/how-it-works#what-survives-between-replies).

Claude can't publish a new skill version from inside a thread; that update happens in admin settings.

### Code review with the Security Guidance plugin

Anthropic's **Security Guidance** [plugin](https://code.claude.com/docs/en/plugins) has Claude review the code it writes. With the plugin on in a channel, Claude is warned about risky patterns as it edits files, and the plugin reviews the code changes in the session's repository when Claude commits, pushes, or finishes a reply, checking for vulnerabilities such as injection, cross-site scripting, and hardcoded secrets. Claude addresses the findings or reports them in the thread.

**Security Guidance** is off by default. Add it on the **Skills and plugins** tab or a bundle's page, and new threads in the channels it covers pick it up. The plugin flags problems and suggests fixes; it doesn't block a commit or a push. To require review before code merges, use your repository's branch protection and required checks.

## Verify the connector saved

* The connector appears on the **Claude's connectors** tab, under **Services** or **Custom hosts**.
* On the connector's page, the **Access from** table lists each credential with the hosts it's sent to, and its **Used at** column shows where it applies.
* A credential marked **Not enabled** is stored, but no allow rule sends it yet, so Claude can't use it. To let Claude reach its hosts with the credential, click **Enable** beside it and confirm.
* A credential a teammate submitted through a setup link waits on the **Requests** tab of [**Notifications** or **Home**](https://claude.ai/admin-settings/notifications?tab=requests) in admin settings as **Approval needed** until you review and approve it.
* New threads pick up new connectors on their own, and a connector that uses a key or token works in a thread that started before you added it.

## Related resources

* [Set a spend limit](/docs/claude-tag/admins/set-spend-limit): fund usage so the connectors you just added can run
* [Configure GitHub access](/docs/claude-tag/admins/configure-github): repository access, managed through the Claude GitHub App
* [How agent identity works](/docs/claude-tag/concepts/agent-identity#agent-proxy): how Agent Proxy attaches the credentials you just added