# Configure per-channel access
Source: https://claude.com/docs/claude-tag/admins/attach-to-scope

Choose which Slack workspaces and channels a Claude Tag bundle applies to, attach bundles to channels by name, and see how access stacks when bundles overlap.

A bundle applies at one of three levels, called scopes, and each has its own page on the **Channels** tab under **Claude's access** at [`claude.ai/admin-settings/claude-tag`](https://claude.ai/admin-settings/claude-tag). The **Slack** page covers every connected workspace and channel, a workspace's page covers the channels in that workspace, and a channel's page covers one channel. Bundles inherit downward through those scopes, and when more than one credential covers a request, Claude uses the one from the narrowest scope.

An Owner in your Claude organization, or a [Claude Tag admin](/docs/claude-tag/admins/restrict-access#delegate-claude-tag-administration), can choose where a bundle applies. Attaching a bundle to channels by name needs an Owner.

This page assumes you have already [paired a workspace](/docs/claude-tag/admins/setup-overview#pair-your-slack-workspace) and [created a bundle](/docs/claude-tag/admins/add-connections).

## How scopes inherit

Bundles stack downward. A channel gets whatever applies on the **Slack** page, plus its workspace, plus anything added to the channel itself.

![Nested boxes. The outermost box is the Slack scope: a bundle attached here is the baseline every channel gets. Inside it, two examples. Outside the workspace box, a channel called another-team in a different workspace gets only the baseline. Inside the workspace box, which adds an optional bundle for channels inside it, two channel boxes: a public channel called general, with no channel bundle, gets the baseline plus the workspace bundle; a private channel, marked with a lock, with its own channel bundle, gets all three, the baseline, workspace, and channel bundles.](https://mintcdn.com/claude-ai/RSTtvSydy0FU_pcP/images/claude-tag/diagrams/scope-inheritance.svg?fit=max\&auto=format\&n=RSTtvSydy0FU_pcP\&q=85\&s=7a225f1cefadc49cd6efaaf093f0b041)

| Scope | What it covers | Access |
| :- | :- | :- |
| **Slack** | Every connected Slack workspace and channel | The baseline set every channel gets |
| Workspace | All channels in one Slack workspace | Inherits **Slack**, plus workspace-level bundles |
| Channel | A single Slack channel, public or private | Inherits **Slack** and the workspace, plus channel-level bundles |

The same stacking applies in reverse. Removing a bundle from a channel removes only that channel's additions, and bundles on the workspace or on **Slack** still apply there.

Memory is also scoped, but differently: there is no organization-wide memory, each channel keeps its own notes, workspace notes saved from public channels are read across the workspace, and a private channel reads the workspace notes but writes only to its own store. See [What Claude Tag remembers](/docs/claude-tag/users/memory).

One-to-one DMs from members who have connected a Claude account run under the member's own claude.ai account. See [how DMs work in this model](/docs/claude-tag/concepts/agent-identity#direct-message-channels). A [DM from a member who hasn't connected a Claude account](/docs/claude-tag/admins/restrict-access#access-in-a-direct-message-from-a-member-without-a-claude-account) reaches bundles. A [group DM](/docs/claude-tag/admins/restrict-access#group-dms) gets the bundles on the workspace's page and on the **Slack** page.

## Choose where a bundle applies

A bundle applies nowhere until you add places to it. A place is **Slack**, a workspace, or a channel, the same three scopes, or a [group of channels matched by name](#attach-a-bundle-to-channels-by-name). You can add a place from either side:

* **From the bundle's page**: on the **Bundles** tab, open the bundle. Under **Where it applies**, turn on the switch for **Slack** or for a workspace, or select **Add place**, pick a channel under **Where**, and select **Add**. Then select **Save changes**.
* **From a workspace's or channel's page**: on the **Channels** tab, open the page, select **Add** under **Claude's access**, choose **Bundle**, and pick the bundle.

To stop a bundle applying somewhere, open the bundle's page and turn off that place's switch under **Where it applies**. For a workspace or channel, you can instead choose **Remove from bundle** from its row menu. Then select **Save changes**.

You can also remove a bundle on a workspace's or channel's own page when the bundle was added to that place directly, from either page. Under **Claude's access**, open the bundle's row menu and select **Remove from** followed by the place's name. The bundle comes off at once.

The change takes full effect in new threads only. A thread already running keeps the skills, plugins, and custom instructions it started with. A connector added after a thread started still works there if you ask Claude to use the service by name. Test with a new top-level thread after changing where a bundle applies. See [What survives between replies](/docs/claude-tag/concepts/how-it-works#what-survives-between-replies).

At the channel's top level, outside any thread, Claude works from a single long-lived channel session. After a configuration change, Claude replaces that session on the next channel message, so top-level replies pick up the change from then on.

### Attach to a workspace

While a bundle is off for **Slack**, every paired workspace is listed under **Where it applies** on the bundle's page. Turn on the workspace's switch and select **Save changes**, or open the workspace's page on the **Channels** tab and add the bundle with **Add > Bundle** under **Claude's access**. To add another workspace, [pair it](/docs/claude-tag/admins/setup-overview#pair-your-slack-workspace) first.

### Attach to a channel

Channels Claude was added to appear on the **Channels** tab automatically, each listed under its workspace. To give one of these channels access beyond the workspace baseline, open its page and add bundles with **Add > Bundle** under **Claude's access**. A channel row shows the name an admin gave the channel's page, the channel's name in Slack, or the raw channel ID.

To find a channel, use the search field on the **Channels** tab. It matches channel names and channel IDs (pasting a channel link copied from Slack also works), and searching a workspace's name shows that workspace's channels.

Sharing a channel changes which bundles apply there:

* **Shared across workspaces in your Enterprise Grid**: bundles on the channel or its workspace don't apply. See [Channels shared across workspaces in your Enterprise Grid](/docs/claude-tag/admins/restrict-access#channels-shared-across-workspaces-in-your-enterprise-grid) for what Claude does there instead.
* **Shared with another company through Slack Connect**: once Claude is [turned on in the channel](/docs/claude-tag/admins/restrict-access#slack-connect-channels), bundles attached directly to the channel apply there, including ones you attached before the channel was shared. Claude can use their connectors for the other company's people in the channel too. [What access Claude has in a Slack Connect channel](/docs/claude-tag/admins/restrict-access#what-access-claude-has-in-a-slack-connect-channel) covers which bundles reach that channel and which don't.

> [!WARNING]
>
> A bundle attached to a public channel grants its access to anyone who joins that channel. In most Slack workspaces, anyone can join a public channel, so the channel's join policy becomes the effective access control for whatever the bundle grants. Keep elevated credentials in private channels.

#### Set up a channel before Claude joins

A channel Claude isn't in yet has no page. To set up a public channel before Claude joins it, type at least two characters of its name in the search field. Public channels without a page are listed under **Channels Claude isn't in**. Select **Add Claude here** to create the channel's page, then add bundles to it. The page's settings apply once someone adds Claude to the channel in Slack, since selecting **Add Claude here** doesn't add Claude to the channel. For a private channel, add Claude to the channel in Slack, and its page appears on the **Channels** tab.

## Attach a bundle to channels by name

A channel rule attaches a bundle to every channel whose name matches a pattern, instead of channel by channel. Adding or removing a bundle on a pattern, or editing the patterns themselves, needs an Owner of your Claude organization.

### Add a channel rule

You can add a rule in any of three places under **Claude's access** at [`claude.ai/admin-settings/claude-tag`](https://claude.ai/admin-settings/claude-tag):

* **The Channels tab**: select **Add**, then **Add a channel rule…**. In the dialog, choose all workspaces or one workspace under **Applies to**, enter the **Channel name pattern**, pick the **Bundle**, and select **Add**. The rule's page opens.
* **The Auto-join channels table**: on the **Advanced** tab of the **Slack** page or of a workspace's page, find **Auto-join channels** under **Channels**. Each row is one channel-name pattern. Select **Add bundle** on the pattern's row and pick the bundle. If the pattern isn't listed yet, add it with **Add pattern** first.
* **The bundle's page**: under **Where it applies**, select **Add place** and type a pattern, such as `inc-*`, under **Where**. Select the **Create channel group** option for that pattern, choose the workspace under **Applies to** if you have more than one, and select **Add**. The rule saves at once and covers that one workspace.

Whichever way you add it, the pattern is also an [auto-join pattern](/docs/claude-tag/admins/restrict-access#block-or-auto-join-channels-by-name), so Claude starts joining matching public channels when they're created or renamed. After adding or changing a rule, test with a new thread in a matching channel.

For example, if your incident channel names start with `inc-`, add a channel rule for `inc-*` with your incident-response bundle. Claude then joins each new public incident channel and has the bundle's access there.

### What a channel rule covers

A channel rule grants its bundle under these conditions:

* **Workspaces**: a rule for all workspaces, or on the **Slack** page, covers matching channels in every connected workspace. A rule on one workspace covers only that workspace's matching channels.
* **Channels Claude is already in**: the rule grants the bundle in every matching channel Claude is in under the scope, including channels it was invited to before the rule existed
* **Joining channels**: only the auto-join patterns, or an invite, add Claude to a channel. The rule itself doesn't.
* **Blocked patterns**: a channel whose name matches a [blocked pattern](/docs/claude-tag/admins/restrict-access#block-or-auto-join-channels-by-name) stays off-limits even when a rule matches it, except in [some Enterprise Grid setups](/docs/claude-tag/admins/restrict-access#blocked-patterns-on-an-enterprise-grid)
* **Channel names, not channel IDs**: a rule matches a channel by its name, not its channel ID. After a channel is renamed, it gets the bundles of rules that match the new name and loses what rules matching only the old name gave it. As with other access changes, this takes full effect in new threads.

A rule's pattern has its own constraints:

* **Pattern syntax**: a rule's pattern follows the same syntax as the other [channel name patterns](/docs/claude-tag/admins/restrict-access#block-or-auto-join-channels-by-name), lowercase with `*` matching any run of characters and `?` matching exactly one
* **Number of rules**: each scope holds up to 50 channel rules, and a rule with more than one bundle counts once for each bundle
* **Organization patterns**: on a workspace's page, the **Auto-join channels** table also lists the organization's patterns, marked **Org-wide**. You can attach a bundle to an **Org-wide** pattern from the workspace's table, and that rule covers only the workspace's matching channels. You edit the pattern itself on the **Slack** page.

> [!WARNING]
>
> A channel rule grants its bundle in every matching channel Claude is in, now or in the future, and anyone who can rename a channel can move it into or out of a pattern. Renaming a channel into a pattern also lets Claude use the bundle's [federated connections](/docs/claude-tag/admins/federated-access/overview) there, unless the channel includes a guest or is shared outside its workspace. Keep elevated credentials out of broad patterns, and add a [blocked channel pattern](/docs/claude-tag/admins/restrict-access#block-or-auto-join-channels-by-name) for name shapes that should never carry access. A blocked channel stays off-limits whatever rules match it, except in [some Enterprise Grid setups](/docs/claude-tag/admins/restrict-access#blocked-patterns-on-an-enterprise-grid).

### Set the environment for channels by name

A channel rule can also choose the [self-hosted environment](https://code.claude.com/docs/en/self-hosted-environments) Claude runs in. For example, a rule for `inc-*` can start sessions in your incident channels on runners inside your network while your other channels stay on the environment they already use. Only an Owner of your Claude organization can set or change a rule's environment.

Before you choose one, check the matching channels for [routines](/docs/claude-tag/concepts/glossary#routine) that Claude created in Slack. Their runs can't start a new session on a rule's environment, so they wait, and Claude doesn't post a notice.

1. On the **Channels** tab under **Claude's access** at [`claude.ai/admin-settings/claude-tag`](https://claude.ai/admin-settings/claude-tag), open the rule's page. If you don't have a rule yet, select **Add**, then **Add a channel rule…**, and fill in the pattern and the bundle. That dialog has the same **Environment** field.
2. In **Environment**, choose a self-hosted environment. On the rule's page, your choice saves as soon as you pick it.
3. Start a new thread in a matching channel. To confirm which environment the channel uses, open the channel's page and find **Environment** under **Sessions** on its **Advanced** tab. When a rule sets it, the line under it reads "Currently" followed by the environment's name and the rule's pattern. In a Slack Connect channel, or one where Claude runs with channel-only access, this line can name the rule even though sessions there don't use it.

To stop using the environment, choose **Inherit** on the rule's page.

If you can't choose an environment on a rule, check these requirements:

* **Bundle**: the rule needs at least one bundle. Removing the rule's last bundle from any page, or deleting the rule, also removes its environment. To swap bundles, add the new one first.
* **Environment access**: the environment must be self-hosted and open to every member of your organization
* **Pattern**: the pattern needs at least one character that isn't a wildcard. To cover every channel that no rule or setting of its own covers, [set the environment on the workspace or on the **Slack** page](/docs/claude-tag/admins/customize#configure-the-environment-for-a-scope) instead.

Include the separator when you write a prefix pattern. `inc-*` matches `inc-1234`, while `inc*` also matches `incoming-leads`.

> [!WARNING]
>
> Anyone who can create or rename a channel can make its name match the pattern, and Claude's new sessions in that channel can then start on your runners. Choose an environment that any channel the rule covers could safely use, which for a rule for all workspaces means channels in every connected workspace. Give each session [its own fresh container or VM](/docs/claude-tag/admins/customize#create-the-environment-and-choose-it-on-a-scope), so that one channel's sessions can't read another's transcripts and memory.

#### Which sessions use an environment set by name

A rule's environment applies to new sessions in matching channels. Sessions already running keep the environment they started on. After a channel is renamed, its new sessions follow the rules that match the new name.

A routine that Claude created in Slack can't start a new session on a rule's environment, so its run waits. Any other [routine](/docs/claude-tag/concepts/glossary#routine) in a matching channel uses the rule's environment unless the routine has its own.

These conversations don't use a rule's environment, and Claude doesn't post a notice when it skips the rule:

* Slack Connect channels
* Direct messages and group DMs
* Channels where Claude runs with [channel-only access](/docs/claude-tag/admins/restrict-access#how-channel-only-works) because a guest is present

A channel's own **Environment** setting takes priority over any rule. So does the setting of the channel that a public code channel (a Slack channel dedicated to one piece of work) was started from. A rule also doesn't replace a workspace or **Slack** page environment that's limited to some members or has been deleted. [Which environment a channel's sessions use](/docs/claude-tag/admins/customize#which-environment-a-channel%E2%80%99s-sessions-use) has the full order. When several rules match a channel, a rule on its workspace is used before a rule for all workspaces. Within the same scope, Claude uses the pattern with the most characters that aren't wildcards.

If the rule's environment is later deleted or limited to some members, new sessions can't start in the channels that use it, and the rule's page shows a warning. Choose another environment or **Inherit** to fix it.

Connectors in the rule's bundles might not work in a self-hosted environment. A [self-hosted Agent Proxy](https://code.claude.com/docs/en/self-hosted-agent-proxy) lets sessions on your runners use the connectors it supports. Federated connections need an Anthropic-hosted environment, so Claude can't use them there even with the proxy. See [the limits of federated access](/docs/claude-tag/admins/federated-access/limits).

### Where rule-attached bundles appear

Each channel rule is listed on the **Channels** tab, and its row opens the rule's page. The rule's page lists its bundles, with **Add bundle** for an Owner, and its **Matching channels** section lists the channels on the **Channels** tab whose names match the pattern. To delete the rule, an Owner chooses **Delete rule** from the page's **⋮** menu.

A channel's own page lists the bundles a rule attaches there as rows in its **Claude's access** table, alongside bundles added to the channel directly. A channel doesn't take rules of its own. To change which bundles a rule attaches, edit the rule. Rules for all workspaces and rules on the channel's workspace apply together.

## Add a single connector, repository, plugin, or skill

To give a place one item without going through a bundle, open the **Slack** page or a workspace's or channel's page from the **Channels** tab, select **Add** under **Claude's access**, and choose **Connector**, **Repository**, **Plugin**, or **Skill**. The dialog opens on that kind's tab, and its **Connectors**, **Plugins**, **Skills**, and **Repositories** tabs switch between kinds. To let Claude reach a host without a credential in that place, choose **Domain** from the same menu, as [Add a domain](/docs/claude-tag/admins/add-connections#add-a-domain) describes.

The dialog's **Connectors** tab lists the connectors already on the **Claude's connectors** tab of **Claude's access**, and below them, under **Connect new**, services you can connect for that place; see [Add a connector](/docs/claude-tag/admins/add-connections#add-a-connection). A credential connected from a workspace's or channel's page is added only to that place, and one connected from the **Slack** page applies everywhere.

The dialog's **Plugins** and **Skills** tabs list the plugins and skills already on the **Skills and plugins** tab of **Claude's access**. On a workspace's or channel's page, an Owner can also search the rest of your organization's library from the dialog. For the steps and the role a Claude Tag admin needs, see [Attach plugins](/docs/claude-tag/admins/add-connections#attach-plugins).

### Check or remove what a place has

The **Claude's access** table lists every connector, plugin, skill, and repository that reaches the place. A bundle from the **Bundles** tab that reaches the place has a row of its own, with the items it brings listed beneath it. The **Inheritance** column says where each bundle, and each item outside a bundle, comes from.

Some items are removed on that page, and others elsewhere:

* **A plugin, skill, or domain whose row reads Added here**: use the row's menu
* **A connector**: the row has no menu. Select the row to open the connector's page, and change where it applies under **Assign access**.
* **A repository**: the row has no menu. [Configure GitHub access](/docs/claude-tag/admins/configure-github) covers where a repository applies.

## Precedence when bundles overlap

A channel sees the **union** of every bundle that applies at the channel itself, its workspace, and **Slack**. Narrower scopes don't replace wider ones; they add to them. Within that union, fixed rules decide which credential and which instructions apply.

### Which credential wins

When two bundles each carry a credential for the same host:

* The credential from the **narrowest scope** is used: channel beats workspace, which beats **Slack**.
* That order applies only to requests a credential covers. A credential can be limited to [certain paths or HTTP methods](/docs/claude-tag/admins/add-connections#restrict-by-path-or-method) on a host. For any other request to that host, Claude uses the next credential that covers the request, in the same order. To keep a channel on one credential for a host, attach credentials for that host only at the channel's own scope.
* Within the same scope, the order isn't admin-configurable. Avoid binding overlapping credentials at the same scope; if you can't predict which key acts, neither can a security review.
* There is no fallback after a failure. If the winning credential gets a `401` or `403`, Claude does not retry with the next one.

### Allowed and blocked domains

When a [block](/docs/claude-tag/admins/add-connections#block-a-domain) and an allow for the same domain both apply to a channel, the scopes they apply at decide the result:

| Where the domain is blocked | Where it's allowed | Result |
| :- | :- | :- |
| A channel, its workspace, or **Slack** | The same scope, by a domain entry or a connector | [Agent Proxy](/docs/claude-tag/concepts/agent-identity#agent-proxy) blocks the requests it receives that the block covers |
| A narrower scope, such as the channel | A wider scope, such as **Slack** | Agent Proxy blocks the requests it receives that the block covers |
| A wider scope, such as **Slack** | A narrower scope, such as the channel, by a domain entry or a connector | Agent Proxy forwards the requests that the narrower scope allows |
| A channel, its workspace, or **Slack** | Only the [environment's network access setting](/docs/claude-tag/admins/add-connections#broad-web-access-through-the-environment) | Agent Proxy blocks the requests it receives that the block covers |

To keep a domain blocked across Slack, also check that no workspace or channel allows it. A `*` domain entry there allows it too, and so does a connector whose [allowed websites](/docs/claude-tag/admins/add-connections#set-allowed-websites) include it.

In an Anthropic-hosted environment, pages Claude opens with its built-in [fetch tool](/docs/claude-tag/concepts/agent-identity#web-search-vs-network-requests) follow the [environment's network access setting](/docs/claude-tag/admins/add-connections#broad-web-access-through-the-environment), and a block doesn't apply to them. To keep that tool from opening a blocked host, see [Block a domain](/docs/claude-tag/admins/add-connections#block-a-domain).

For how a [self-hosted Agent Proxy](/docs/claude-tag/concepts/security-and-data#what-a-self-hosted-agent-proxy-sends-to-anthropic) handles a request, see [Path of a session's request through the self-hosted Agent Proxy](https://code.claude.com/docs/en/self-hosted-agent-proxy#path-of-a-session%E2%80%99s-request-through-the-agent-proxy).

### Repositories and plugins

Repository grants and plugins from every bundle that applies are combined as a union; a channel gets every repo and plugin from any bundle in its chain. To see what applies to a channel, open its page from the **Channels** tab. Its **Claude's access** table lists everything that applies there, inherited items included, as [Add a single connector, repository, plugin, or skill](#add-a-single-connector-repository-plugin-or-skill) describes.

### Custom instructions

Per-scope custom instructions are **concatenated**, **Slack** first, then workspace, then channel. A channel's instructions add to, rather than replace, what's set above it. To write them, see [Add custom instructions](#add-custom-instructions).

## Set and restrict custom instructions

[Add custom instructions](#add-custom-instructions) on a scope's page, check the [other instruction layers](#instruction-layers) that apply in the same channel, and [restrict who can edit a channel's instructions](#restrict-who-can-set-channel-instructions).

### Add custom instructions

Each scope can carry custom instructions, which are standing guidance Claude reads in every session there, like team conventions or where to file tickets. The field is on the **General** tab of each scope's page on the **Channels** tab. It's labeled **Slack instructions** on the **Slack** page, and **Workspace instructions** or **Channel instructions** on a workspace's or channel's page. The field doesn't save as you type, so save your edit from the bar that appears under it.

Channel members reach the same field for the channel scope through the **Configure** page, linked in the footer of any Claude reply in the channel, without going through admin settings. Both entry points write the same instructions, so a change from either place is visible in the other.

#### Instruction format

The field is plain text, inserted as written; there is no include or template syntax, and `{{include:...}}` is passed through literally. To give Claude a repository's `CLAUDE.md`, [grant the repository](/docs/claude-tag/admins/configure-github#grant-repository-access) and name it in the request; its `CLAUDE.md` loads after the clone completes.

#### What Claude reads in a channel

What Claude reads in a channel is the concatenated custom instructions of its scope chain, the instructions of each bundle that applies there, and the `CLAUDE.md` of any repository it clones. Projects in claude.ai don't apply here; Claude doesn't read a Project's instructions or knowledge in Slack, and a channel can't be pointed at a Project.

#### When a new instruction applies

A new instruction applies to sessions started after you save it. Claude reads it in every new thread right away, keeps the old text in a thread that's already running, and picks it up at the channel's top level on the next channel message, when it replaces the channel's session (see [Choose where a bundle applies](#attach-the-bundle)). Claude doesn't read a channel's instructions in another channel or in a DM. To confirm what a session is reading, start a new thread and ask Claude to repeat its admin instructions.

### Instruction layers

The table lists the kinds of standing instruction that can apply in a channel and who writes each.

| Layer | Who writes it | Where |
| :- | :- | :- |
| Custom instructions | Owner for any scope; [Claude Tag admin](/docs/claude-tag/admins/restrict-access#delegate-claude-tag-administration) for workspace and channel scopes; channel members and [channel managers](/docs/claude-tag/admins/restrict-access#delegate-channel-setup-to-channel-managers) for the channel scope, unless members are [restricted](#restrict-who-can-set-channel-instructions) | The instructions field on a scope's page in admin settings, or the **Configure** link in any reply footer for the channel scope |
| Bundle instructions | An Owner or a [Claude Tag admin](/docs/claude-tag/admins/restrict-access#delegate-claude-tag-administration) | The **Instructions** section of the bundle's page. They apply wherever the bundle applies |
| Channel memory | Anyone in the channel | By telling Claude to remember |
| Task prompt | The requester | The message itself |

Channel members can shape how Claude responds in their channel through memory, but they can't change which credentials or repositories it has; that's bundle configuration. See [who controls what](/docs/claude-tag/admins/customize) for the full split.

Custom instructions are read ahead of the conversation and take priority in practice, but they're guidance, not an enforced guardrail. Don't rely on them to block actions; use access controls for that.

### Restrict who can set channel instructions

By default, anyone in a channel who is also a member of your Claude organization can edit that channel's instructions from the **Configure** link in Claude's reply footer. The **Channel member edits** setting controls this. It's under **Channels** on the **Advanced** tab of the **Slack** page and of each workspace's and channel's page.

| Option | Effect |
| :- | :- |
| **Inherit** | Follow the parent scope's setting |
| **Allow** | Members can edit channel instructions from the Configure link |
| **Block** | Members can't change channel instructions, the channel's default model, or its [**How Claude participates**](/docs/claude-tag/users/when-claude-responds#turn-automatic-replies-on-or-off) setting |

A chain of scopes that all inherit resolves to **Allow**. Set **Block** on a workspace's page or on the **Slack** page to lock channel instructions across every channel beneath it. A [channel manager](/docs/claude-tag/admins/restrict-access#delegate-channel-setup-to-channel-managers) can still edit instructions, change the default model, and change **How Claude participates** from the Configure page in a channel assigned to them when **Block** is set.

## Verify the bundle is live

* The bundle's page lists the new place under **Where it applies**, and the place's page lists the bundle as a row in its **Claude's access** table.
* A test task in the pilot channel uses the bundle's connections, and the action appears in the connected service's audit log under your service account.

Repeat the steps in [Choose where a bundle applies](#attach-the-bundle) for any other workspaces and channels that need the bundle's access.

## Related resources

* [Getting started for users](/docs/claude-tag/users/getting-started): what your team does once the bundle is live
* [Restrict where Claude Tag operates](/docs/claude-tag/admins/restrict-access): narrow where it responds