# Attribute costs to users
Source: https://claude.com/docs/claude-tag/admins/attribute-costs

Pull channel spend per Slack user from the Usage and Cost Analytics API for showback or chargeback reporting, and see how Claude's work is attributed to people.

You can pull Claude Tag channel spend broken out by the Slack user Claude did the work for. The [Usage and Cost Analytics API](https://platform.claude.com/docs/en/manage-claude/usage-cost-analytics-api) reports your organization's spend, and grouping its [cost endpoint](https://platform.claude.com/docs/en/api/beta/organization/analytics/cost/list) by `claude_tag_user_id` returns one row per attributed Slack user. Use the rows to attribute spend to people or departments for showback and chargeback reporting.

The Analytics API is available to organizations on a Claude Enterprise plan. To call it, you need an API key with the `read:analytics` scope. Only your organization's primary owner can create that key, at [`claude.ai/admin-settings/api-access`](https://claude.ai/admin-settings/api-access). See [Get access to the Claude Enterprise Analytics API](https://platform.claude.com/docs/en/manage-claude/analytics-api#get-access-to-the-claude-enterprise-analytics-api) for the steps.

On the [analytics page](https://claude.ai/analytics/claude-tag) in claude.ai you see spend by channel and by kind of work, not by user. For spend by user, use the cost endpoint.

## Get spend per user

Call `GET /v1/organizations/analytics/cost` with `claude_tag_user_id` in `group_by[]`. The endpoint is in beta, so send the `anthropic-beta: analytics-usage-cost-2026-08-24` header on every request. This example requests one week of spend, one row per user per day:

```bash theme={null}
curl --globoff "https://api.anthropic.com/v1/organizations/analytics/cost?\
starting_at=2026-09-01T00:00:00Z&\
ending_at=2026-09-08T00:00:00Z&\
group_by[]=claude_tag_user_id&\
time_bucket_width=1d&\
products[]=claude-tag&\
limit=1000" \
  --header "anthropic-version: 2023-06-01" \
  --header "anthropic-beta: analytics-usage-cost-2026-08-24" \
  --header "x-api-key: $ANALYTICS_API_KEY"
```

`products[]=claude-tag` limits the report to Claude's usage in Slack, such as Claude's work in channels and [DMs from members who haven't connected a Claude account](/docs/claude-tag/admins/restrict-access#direct-messages-from-members-without-a-claude-account). One-to-one DMs from members who have connected a Claude account bill to the sender's own seat and are reported under `claude-tag` too, so this filter includes them.

Each row's `group.claude_tag_user_id` is a Slack user ID such as `U0123ABCDEF`, not a claude.ai user ID. The value can be null: that row is spend with no attributed user, and [How costs map to users](#how-costs-map-to-users) lists those cases. When a response has `has_more` set to `true`, repeat the request with its `next_page` value as the `page` parameter until you have every row. For the full parameters and response schema, see the [cost endpoint reference](https://platform.claude.com/docs/en/api/beta/organization/analytics/cost/list), which also covers grouping by `slack_channel_id` and `claude_tag_category`.

> [!WARNING]
>
> Use `/v1/organizations/analytics/cost` for per-user spend, because `/v1/organizations/analytics/cost_report` can drop people at larger organizations. The `cost_report` endpoint keeps only the top 100 combinations in each time bucket and gives no warning about the rest.

## How costs map to users

Channel spend is attributed to at most one Slack user at a time, by these rules:

* **Work someone asked for goes to the person who asked.** Spend for each of Claude's replies goes to the member whose message Claude was responding to, so when several people address Claude in one thread, the spend is split across them.
* **Work Claude picks up on its own goes to a person in the thread where it did the work.** That person is the member whose message Claude acted on, if there is one. Otherwise it is whoever mentioned Claude into the thread, or, if no one did, the person who started the thread.
* **Scheduled routines go to the person who set the routine up.**
* **The null row collects spend with no attributable person.** Examples are:
  * the [channel session's](/docs/claude-tag/concepts/how-it-works#lifecycle-of-a-request) own work, which is `monitoring` spend
  * work Claude started on its own in a thread started by Claude, another app, or a bot, which is `proactive` spend
  * a routine whose creator can't be identified

Per-user rows can therefore sum to less than your Claude Tag total.

Per-user attribution doesn't change billing. Channel work still bills to your organization's usage balance, not to any user's seat. See [Set a spend limit](/docs/claude-tag/admins/set-spend-limit) for the billing split.

## Related resources

* [Get cost by dimension](https://platform.claude.com/docs/en/api/beta/organization/analytics/cost/list): the cost endpoint's parameters, response schema, and limits
* [Usage and Cost Analytics API](https://platform.claude.com/docs/en/manage-claude/usage-cost-analytics-api): the beta header, data freshness, and moving from `cost_report`
* [Analytics APIs](https://platform.claude.com/docs/en/manage-claude/analytics-api): key setup, data freshness, and pagination
* [Set a spend limit](/docs/claude-tag/admins/set-spend-limit): what bills to the organization's balance versus a user's seat