# Review what Claude Tag has done
Source: https://claude.com/docs/claude-tag/admins/audit

Claude Tag actions appear under its own service accounts in each connected tool's audit log. See what the Activity page covers, how to trace an action to its source, and where each connected tool keeps logs.

Use this page to review what Claude Tag is doing across your organization: which routines are scheduled, what memory it has saved, and where to find records of its actions.

The **Activity** page opens for Owners of your Claude organization. The other trails on this page are visible to anyone with access to the underlying surface.

Claude Tag activity is auditable in these places:

* **[The Activity page](#what-the-activity-page-lists)** in admin settings, with tabs for scheduled work, memory, and network events
* **Memory files** for each workspace, and for each channel that has memory of its own (open the workspace's or channel's page from the **Channels** tab under **Claude's access**, then choose **View memory files** from its **⋯** menu, if the menu lists it), where you can review what Claude has saved
* **[Attribution on each action](#trace-an-action-to-its-source)** Claude takes in a connected tool
* **[The audit logs of each connected service](#trace-an-action-to-its-source)**, where its actions appear under the service account you provisioned
* **[Session transcripts](#read-claude-tag-session-transcripts)**, which you read through the Compliance API on the Enterprise plan

## What the Activity page lists

To open the **Activity** page, go to [`claude.ai/admin-settings/claude-tag/audit`](https://claude.ai/admin-settings/claude-tag/audit), or select **Claude Tag** in the admin settings sidebar and then **Activity** under it. The page has these tabs:

| Tab | What it shows |
| :- | :- |
| **Scheduled work** | The routines set up in channels across your organization, with a **Scope** filter and a per-row **⋮** menu with actions such as **View details**, **Pause** or **Resume**, and **Delete** |
| **Memory** | Each scope's memory files, where you can read what Claude has saved for that workspace or channel. Owners can also edit or delete entries there. |
| **Network events** | A best-effort hourly JSON export of the outbound requests Claude made through [Agent Proxy](/docs/claude-tag/concepts/agent-identity#agent-proxy). Some Git and MCP traffic isn't included, and [other requests can be missing](#what-the-network-events-export-can-miss). Select a date and hour to download. |

Each routine on the **Scheduled work** tab shows **Created by** (the member who set it up) in its **View details** dialog. There is no per-action log of every task and who asked. To follow up on one action, see [Trace an action to its source](#trace-an-action-to-its-source).

### What the network events export can miss

The export on the [**Activity** page's](https://claude.ai/admin-settings/claude-tag/audit) **Network events** tab is best effort. A request can go through without an entry in the export, so a missing entry doesn't show that Claude didn't make the request.

For a request that a [self-hosted Agent Proxy](/docs/claude-tag/concepts/security-and-data#what-a-self-hosted-agent-proxy-sends-to-anthropic) forwards itself, the entry records Anthropic's answer to the proxy, not that the proxy sent the request, so it has no response status. See [Network events from a self-hosted Agent Proxy](/docs/claude-tag/concepts/data-lifecycle#network-events-from-a-self-hosted-agent-proxy).

To find out whether Claude made a request to a connected service, check [that service's audit log](#trace-an-action-to-its-source) as well as the export. On the Enterprise plan with the [Compliance API](https://platform.claude.com/docs/en/manage-claude/compliance-api-access) enabled, also check the [session's transcript](#read-claude-tag-session-transcripts), which includes Claude's tool calls and their results.

## Read Claude Tag session transcripts

If your organization is on the Enterprise plan and has the [Compliance API](https://platform.claude.com/docs/en/manage-claude/compliance-api-access) enabled, you can [list Claude Tag sessions and read their transcripts](https://platform.claude.com/docs/en/manage-claude/compliance-sessions#retrieve-remote-sessions) through the API. A transcript includes the text of prompts, Claude's responses, and tool calls with their results.

## Trace an action to its source

In channels, Claude acts as itself unless a task uses a member's [personal connectors](/docs/claude-tag/concepts/personal-connectors), which run with that member's permissions and are recorded under their name. Each action Claude takes as itself carries the service-account identity:

* **In Slack**, it posts as the Claude app, and its work happens in threads anyone in the channel can read.
* **On code**, commits and pull requests show the Claude GitHub App as the author, and each one links back to the Slack thread it came from.
* **In every other connected service**, actions appear under the service account you created for the connector.

That last one is the general-purpose trail: because you provisioned the credential, the connected service's audit log shows Claude's actions under an account your security team already monitors.

## See what's scheduled in a channel

Anyone in the channel can see its standing work. Ask in the channel:

```text wrap theme={null}
@Claude what triggers do you have set up in this channel?
```

Claude lists the channel's scheduled jobs and watches, and anyone there can ask it to disable one.

Routines run with the channel's credentials, so the channel listing is also the permission picture. See [proactivity](/docs/claude-tag/users/proactivity#manage-standing-work).

## Related resources

* [How agent identity works](/docs/claude-tag/concepts/agent-identity): how attribution differs in channels and DMs
* [Restrict where Claude Tag operates](/docs/claude-tag/admins/restrict-access): the controls when an audit turns something up
* [Security and data handling](/docs/claude-tag/concepts/security-and-data): the model behind the trails