# Configure GitHub access
Source: https://claude.com/docs/claude-tag/admins/configure-github

Give Claude its own GitHub identity through the Claude GitHub App. Covers linking your GitHub organization, granting repositories, and GitHub Actions.

> [!TIP]
>
> Using GitLab instead of GitHub? See [Configure GitLab access](/docs/claude-tag/admins/configure-gitlab). GitLab uses a service-account token rather than an installed app.

Claude Tag gives Claude its own GitHub identity, the Claude GitHub App, so pull requests it opens from a channel or a DM are authored by Claude rather than by a person. You only need GitHub access if a team will hand Claude code work: branches, pull requests, review, or CI follow-up.

You link GitHub once for your Claude organization, then choose which repositories Claude can use in each workspace and channel.

## Link your GitHub organization

> [!NOTE]
>
> The person who completes the link must be both an **owner of the GitHub organization** and an **Owner in your Claude organization**. If you aren't a GitHub organization owner, click the **Not the GitHub owner? Send instructions** link in the **GitHub** section of [**Organization settings > Git providers**](https://claude.ai/admin-settings/source-control). In the dialog that opens, click **Copy message** to copy a request you can send to someone who is.

**1. Open the Git providers page**

Go to **Organization settings > Git providers** at [`claude.ai/admin-settings/source-control`](https://claude.ai/admin-settings/source-control). This page is shared with Claude Code; one connection serves both products. Until the Claude GitHub App is installed, you can also reach this page from Claude Tag admin settings. On the **Claude's connectors** tab under **Claude's access**, click **Add** and select **GitHub**.

**2. Connect GitHub**

Beside the **GitHub** heading, click **Connect** (the button reads **Add organization** once a GitHub account is connected) and complete the GitHub authorization. After authorizing, the table in the **GitHub** section lists the GitHub accounts the Claude GitHub App is installed on. The **Type** column reads **Organization** or **Personal**. In the **Status** column, an account already linked to your Claude organization shows **Connected**, and one that still needs linking shows **Not linked**.

**3. Link or install**

If your organization's row reads **Not linked**, select the **Link** button next to it. If it isn't listed at all, click **Add organization** beside the **GitHub** heading and complete the install on github.com; you're returned to this page with the organization's row showing **Connected**.

An organization can also be missing from the table because single sign-on (SSO) on GitHub hides it. A note under the table counts the organizations hidden that way. To make them appear, authorize the Claude app for those organizations on GitHub.

* An **Enable GitHub integration** button under the table means the GitHub connector is off for your Claude organization, so no accounts to link are listed; click it to turn the connector on
* A disabled **Link** button means you can't link that account yet; the button's tooltip names the reason, such as not being an owner of that GitHub organization
* A **Needs permissions** status means the installation has a pending request; **Review permissions** takes you to github.com to approve it
* An **Authorize SSO** button in place of **Link** means your GitHub token isn't authorized for that organization's SSO; the button opens github.com to authorize it, and you link after returning

## Grant repository access

The remaining steps are in Claude Tag admin settings, not GitHub's settings. Granting repositories requires the **Owner** role or the [**Claude Tag Admin** permission](/docs/claude-tag/admins/restrict-access#delegate-claude-tag-administration) in your Claude organization. A [channel manager](/docs/claude-tag/admins/restrict-access#delegate-channel-setup-to-channel-managers) can also add repositories to their own channel, limited to repositories their GitHub account is an admin of.

The GitHub page, a bundle's page, and a workspace's or channel's own page each offer the repositories the Claude GitHub App's installations reach, so you can grant a repository that no bundle holds yet. Pick repositories for each place on the GitHub page, or put them in a bundle to give a group of places the same set.

### Pick repositories for a workspace or channel

**1. Open the GitHub page**

Go to [**Organization settings > Claude Tag**](https://claude.ai/admin-settings/claude-tag). Under **Claude's access**, select the **Claude's connectors** tab and open **GitHub**.

**2. Find the place**

Under **Assign access**, find the row for where Claude should use the repositories: **Slack** for every workspace and channel, or a workspace or channel. If the place isn't listed, click **Add place**, choose it under **Where**, and click **Add**.

**3. Pick the repositories**

In the place's **Access** column, click **Select access**, or the repositories already picked there, and select each repository Claude should use. Selecting **Every repository in** an account also covers repositories created in it later, and asks you to confirm with **Connect all**. To attach a bundle that holds repositories instead, select it under **Bundles** in the same picker.

**4. Save the changes**

Click **Save changes**.

To add a repository from a workspace's or channel's own page instead, open the page from the **Channels** tab, and under **Claude's access**, click **Add**, select **Repository**, pick the repository on the **Repositories** tab, and click **Add**.

### Grant repositories through a bundle

A [bundle](/docs/claude-tag/admins/add-connections#create-a-bundle)'s places decide which channels can use the repositories in it.

**1. Open a bundle**

Go to [**Organization settings > Claude Tag**](https://claude.ai/admin-settings/claude-tag). Under **Claude's access**, select the **Bundles** tab and open the bundle, or click **Add** to create one.

**2. Add repositories**

Under **What's in it**, click **Add** and choose **Repository**. In the dialog that opens, pick the **GitHub account** when more than one is linked, then search for a repository and select it. To grant every repository in the account's GitHub App installation, including ones added later, select the **Every repository in** option for that account. Click **Add**, and for the **Every repository in** option, confirm with **Connect all**. Before any GitHub account is linked, the dialog reads "Connect a GitHub account to your organization first."

**3. Choose where the bundle applies**

Under **Where it applies**, turn on the switch in the **Slack** row to apply the bundle in every workspace and channel, or in a workspace's row to apply it in that workspace. For a channel, click **Add place**, choose the channel under **Where**, and click **Add**. Then click **Save changes**.

### Grant a repository read-only

Set a repository to **Read-only** when Claude should read it but not change it. In a channel, the Claude GitHub App can then clone the repository and read its issues and pull requests, but it can't push, open pull requests, or comment. The level doesn't apply in one-to-one DMs from members who have connected a Claude account, because those run on [the member's own account](/docs/claude-tag/concepts/agent-identity#direct-message-channels).

A repository starts at **Read and write** the first time you grant it. The **Every repository in** option and repositories on a registered [GitHub Enterprise host](#github-enterprise) are always **Read and write**. For any other repository, an Owner or a Claude Tag admin sets the level in [**Organization settings > Claude Tag**](https://claude.ai/admin-settings/claude-tag), under **Claude's access**:

* **In a bundle**: open the bundle from the **Bundles** tab. To add a repository, click **Add** under **What's in it**, choose **Repository**, and select the repository. Select **Read-only** in the menu beside it, then click **Add**. To change a repository the bundle already holds, open the **⋮** menu on its row and select **Read-only**.
* **For a place on the GitHub page**: select the **Claude's connectors** tab and open **GitHub**. In the place's **Access** column, select the repository, select **Read-only** in the menu beside it, and click **Save changes**. To change a repository already picked there, clear it and click **Save changes**. Then select it again, select **Read-only** in the menu beside it, and click **Save changes**.

A **Read-only** level applies only where no other grant gives Claude write access to the repository. If another grant that applies to the channel gives the repository at **Read and write**, or covers it through **Every repository in**, the repository stays writable in that channel. To check which level applies in a channel, go to [**Claude's access > Channels**](https://claude.ai/admin-settings/claude-tag?access=channels) and open the channel's page. Its **Claude's access** table marks a repository **Read-only** when nothing that applies to the channel gives Claude write access to it.

## Verify GitHub access

* The GitHub organization shows as **Connected** in the **GitHub** section at [`claude.ai/admin-settings/source-control`](https://claude.ai/admin-settings/source-control).
* On the **Claude's connectors** tab under **Claude's access**, select **GitHub**. Its page shows how many GitHub accounts the Claude GitHub App is installed on. Its **Access from** table lists each repository picked for a place and each repository a bundle holds. The **Set by** column reads **Here** for a repository picked for a place, or names the bundle that holds it, and **Used at** names where each one applies.
* For the end-to-end check, open a draft PR from a test channel; see [Verify the bundle is live](/docs/claude-tag/admins/attach-to-scope#verify-the-bundle-is-live).

### If Claude can't reach a repository

When Claude replies "That environment or repo isn't configured for Claude Code", or reports that GitHub returned a 403, check these in order.

| Check | Where |
| :- | :- |
| The GitHub organization that owns the repository shows **Connected** in the **GitHub** section | [`claude.ai/admin-settings/source-control`](https://claude.ai/admin-settings/source-control). An installation still waiting on a GitHub organization owner shows **Needs permissions**; **Review permissions** opens the approval on github.com. |
| The repository reaches the channel | In [**Organization settings > Claude Tag**](https://claude.ai/admin-settings/claude-tag), open the channel's page from the **Channels** tab under **Claude's access**, and look for the repository in its **Claude's access** table. A repository granted in a bundle that doesn't apply to the channel isn't reachable there. |
| If the 403 is on a push, pull request, or comment, the repository isn't marked **Read-only** | The **Claude's access** table on the channel's page. To let Claude write to the repository, select **Read and write** where you [set its level](#grant-a-repository-read-only). |

After granting a repository, start a fresh thread in the channel and name the repository in the first message.

A `403` that names a GitHub Actions operation, such as "repository_dispatch is not permitted for this session type.", is a different error. It says nothing about repository access; see [What Claude can do with GitHub Actions](#what-claude-can-do-with-github-actions).

## How granted repositories reach a session

Granting a repository in a bundle makes it *available* to Claude in any channel where that bundle applies. It doesn't clone the code into a session on its own. A session starts with no repositories checked out; Claude clones one when the request names it, or when someone in the thread tells it which repository to add. Tell your team to name the repository in the first message of a code task.

### What loads from a repository

When Claude clones a granted repository into a session, its Claude Code configuration loads on the next turn after the clone completes, so project context arrives without further prompting:

* `CLAUDE.md`, `.claude/CLAUDE.md`, and `.claude/rules/*.md` load as project context
* Skills in `.claude/skills/` load, so Claude can use them in the session

[Hooks](https://code.claude.com/docs/en/hooks) in a repository's `.claude/settings.json` don't run in the session. A repository's `.mcp.json` is never loaded.

Repository skills apply only in sessions that have the repository. To give a skill to every channel under a scope, add it through a [skills repository](/docs/claude-tag/admins/skills-repo).

### Install project dependencies

Every session runs in an isolated sandbox with a standard set of preinstalled tools. There are two places to add what a project needs beyond that set, such as a specific language runtime or a database client:

* **For every session in a channel**, an admin adds the install commands to the setup script of the environment the channel's sessions run on. See [Configure the environment for a scope](/docs/claude-tag/admins/customize#configure-the-environment-for-a-scope).
* **For one repository**, add the install commands to the repository's `CLAUDE.md`.

Claude follows `CLAUDE.md` as guidance when it starts work that needs it, not as an unconditional setup step. Write each install as a precondition of the work it supports, for example "install the SDK before building or running tests", so Claude runs it when a task touches that code. The sandbox is fresh for every session, so the installs repeat each time Claude works in the repository.

Prefer the standard package manager and its default registry over a vendor install script or a third-party package source. Package managers such as `apt`, `pip`, `npm`, and `dotnet` reach their default registries from the sandbox; downloads from other hosts can be blocked at the sandbox's [egress boundary](/docs/claude-tag/concepts/security-and-data#network-egress). An Owner or a [Claude Tag admin](/docs/claude-tag/admins/restrict-access#delegate-claude-tag-administration) can allow an additional host with a domain entry on a bundle; see [Allow a host without a credential](/docs/claude-tag/admins/add-connections#allow-a-host-without-a-credential).

## What Claude can do with GitHub Actions

In a channel, Claude acts on GitHub as the Claude GitHub App, and that identity carries a fixed set of GitHub Actions permissions. In a repository granted [**Read-only**](#grant-a-repository-read-only), Claude can read workflow runs but not change them. Adding `api.github.com` as a [custom connector](/docs/claude-tag/admins/connections/custom) with your own token doesn't change these permissions; Claude's GitHub requests always act as the Claude GitHub App.

In a repository granted **Read and write**, Claude can:

* Read workflow runs, jobs, logs, and artifacts, so it follows a pull request's CI and reports the result
* Re-run a workflow run or its failed jobs, cancel a run in progress, and dispatch a `workflow_dispatch` workflow
* Delete runs, logs, or artifacts, and enable or disable a workflow
* Trigger `push` and `pull_request` workflows by pushing a branch or opening a pull request, the same way any other author does
* Edit files under `.github/workflows/` and open a pull request with the change, like any other file

Claude can't:

* Send a `repository_dispatch` event
* Approve a workflow run that's waiting on approval, or its pending deployments

A request for either is refused with a `403`; a `repository_dispatch` request returns "repository_dispatch is not permitted for this session type." Approving a held run or a pending deployment releases a checkpoint GitHub inserted for a person, so do it from the repository's **Actions** tab on github.com.

## Require a second approval on Claude's pull requests

Claude is the author of the pull requests it opens, from a channel or a DM, so GitHub's rule against approving your own pull request applies to Claude and not to the person who asked for the change. On a branch that requires one approving review, the person who asked Claude for a change can approve and merge it alone. If you want a second person to look at Claude's work before it merges, require the second review in GitHub.

GitHub gives you two ways, both set in a branch protection rule or ruleset on each branch Claude opens pull requests against.

* **Require two approving reviews.** GitHub's built-in setting. It applies to pull requests from people too.
* **Require a status check that only Claude's pull requests must pass.** A check you build and maintain, for example a GitHub Actions workflow that fails on pull requests authored by `claude[bot]` (or by your own app's `<slug>[bot]` login on [GitHub Enterprise Server](#github-enterprise-server)) until two people have approved, and passes on pull requests people open.

With either, also turn on dismissing stale approvals when new commits are pushed, so an approval doesn't carry over to a later push. See [About protected branches](https://docs.github.com/en/repositories/configuring-branches-and-merges-in-your-repository/managing-protected-branches/about-protected-branches) and [About status checks](https://docs.github.com/en/pull-requests/reference/status-checks) in GitHub's documentation.

## Scheduled work uses the same connection

Scheduled jobs use the same GitHub connection as interactive work, with nothing extra to configure. A recurring job that can't reach its repository skips that run and retries on its next schedule; after three consecutive failed runs spanning at least an hour, it disables itself. A one-time job that can't reach its repository is disabled on the first failure; the routine's page shows why.

## GitHub Enterprise

### GitHub Enterprise Cloud with data residency

Organizations on `*.ghe.com` (Enterprise Cloud with Data Residency) are registered the same way as a GitHub Enterprise Server host below.

### GitHub Enterprise Server

GitHub Enterprise Server instances are supported when reachable from the public internet. A GHES host on a private network without a public address can't be connected.

On GHES, you create the GitHub App on your own instance instead of installing Anthropic's. The setup is shared with Claude Code; follow the [Claude Code GitHub Enterprise Server guide](https://code.claude.com/docs/en/github-enterprise-server) to create and register the app. After you register the GHE host, the dialog for adding a repository to a bundle shows a **GitHub instance** picker; select your host there to grant its repositories.

Registering a GHE host with your Claude organization isn't fully self-serve. Raise it with your account team if the guide doesn't get you all the way through.

#### GitHub Enterprise Server in direct messages

In a [one-to-one direct message](/docs/claude-tag/concepts/agent-identity#direct-message-channels), Claude reaches repositories on a registered host through the sender's own GitHub Enterprise account instead of the bundle's grants. Claude adds a repository to a DM session only when both of these are true:

* The sender's GitHub Enterprise account has push access to the repository
* Your GitHub App's installation on the instance includes the repository

If the sender hasn't connected their GitHub Enterprise account on claude.ai yet, Claude replies with a link to connect it. After connecting, the sender asks Claude to add the repository again.

In channels, Claude uses the repositories granted through bundles, as it does for github.com. A person's own GitHub Enterprise connection doesn't apply in channels.

## Related resources

* [Configure per-channel access](/docs/claude-tag/admins/attach-to-scope): add the bundle to the workspaces and channels that need it
* [Set up routines](/docs/claude-tag/users/proactivity): the scheduled jobs that use this connection