# Configure GitLab access
Source: https://claude.com/docs/claude-tag/admins/configure-gitlab

Give Claude its own GitLab identity to read projects, manage issues, review merge requests, and check pipelines. Covers the account, token, and connector.

Connecting GitLab lets Claude read repository contents, manage issues, review and comment on merge requests, and check pipeline status from any channel where the GitLab connector applies, all through the GitLab API. Unlike GitHub, there is no Claude app to install in GitLab. Instead, you give Claude its own GitLab user and add that user's personal access token as a connector.

The connector is API-only. The token authenticates GitLab API requests, not git, so over HTTPS, cloning a private project or pushing to any project fails, even with the connector in place. To clone a repository into the session workspace, connect it through [GitHub](/docs/claude-tag/admins/configure-github) instead.

A dedicated service account keeps Claude's GitLab activity attributed to a single identity you control. You decide which groups and projects it can reach by granting that account membership the same way you would for a person, and you can revoke or rescope it at any time without touching anyone else's access.

## Prerequisites

* The **Owner** role or the [**Claude Tag Admin** permission](/docs/claude-tag/admins/restrict-access#delegate-claude-tag-administration) in your Claude organization, to add a connector.
* Permission in GitLab to create a user (or a [service account](https://docs.gitlab.com/user/profile/service_accounts/) on tiers that offer it) and to add that user to the groups or projects Claude should reach.

## Create a dedicated GitLab account for Claude

Create a GitLab user that exists only for Claude, for example `claude@yourcompany.example.com`. On GitLab Premium or Ultimate, a [service account](https://docs.gitlab.com/user/profile/service_accounts/) is the cleanest fit because it is clearly non-human. On other tiers, a regular user works the same way; treat it as a bot seat.

Set the account's display name and avatar to whatever you want teammates to see on Claude's comments and issue activity.

## Grant the account access to your groups and projects

Add the service account as a member of each GitLab group or project Claude should work in. Granting at the group level is usually simpler than adding it to projects one at a time, and it means new projects in that group are reachable without another grant.

The role you grant determines which API calls succeed. Grant the lowest role that covers what you want Claude to do: reading code and browsing issues and merge requests needs less than creating issues, posting review comments, or acting on pipelines. See GitLab's [permissions reference](https://docs.gitlab.com/user/permissions/) for what each role allows.

## Generate a personal access token

Create a [personal access token](https://docs.gitlab.com/user/profile/personal_access_tokens/) for the account. For a GitLab.com service account, create the token from the group's service account settings or through the API; for a regular bot user, sign in as it and create the token from its profile. The token starts with `glpat-`.

| Scope | When to grant it |
| :- | :- |
| `api` | Read and write. Required for Claude to create and update issues, post comments, and act on pipelines. |
| `read_api` | Read-only. Use this instead of `api` if you want Claude to browse and answer questions but never write. |

Set an expiry that matches your rotation policy, and store the token somewhere you can retrieve it once; GitLab shows it only at creation.

> [!NOTE]
>
> Group access tokens and project access tokens also work in the same field. The service-account approach is recommended because one token covers every group you add the account to, and the identity on comments and issues is yours to name. A group or project token is scoped to that single group or project and appears under a GitLab-generated bot name.

## Add the token as a connector

The first GitLab token you add from the **Claude's connectors** tab is on in every workspace and channel as soon as you save it. To add GitLab for only the channels a bundle covers, add it from the bundle's page under **What's in it** instead; see [Create a bundle](/docs/claude-tag/admins/add-connections#create-a-bundle). To add it for one workspace or channel, [connect it from that place's page](/docs/claude-tag/admins/add-connections#connect-a-service-for-one-workspace-or-channel).

**1. Open Claude's connectors**

Go to [**Organization settings > Claude Tag**](https://claude.ai/admin-settings/claude-tag). Under **Claude's access**, select the **Claude's connectors** tab and click **Add**.

**2. Connect GitLab**

Search for **GitLab** and select it. Paste the token into **Claude’s personal access token** and click **Connect**.

**3. Choose where GitLab applies**

If this is GitLab's first token, GitLab is now on in every workspace and channel. A later token starts off everywhere until you pick its places under **Assign access** on GitLab's page. To use GitLab in only some channels, [restrict it on GitLab's page](/docs/claude-tag/admins/add-connections#restrict-a-connector-to-some-channels).

**4. Add the GitLab plugin**

If your organization's plugin library includes a GitLab plugin, add it where GitLab applies so Claude knows how to call the GitLab API. See [Attach plugins](/docs/claude-tag/admins/add-connections#attach-plugins). The connector works without the plugin, which adds ready-made workflows.

[Agent Proxy](/docs/claude-tag/concepts/agent-identity#agent-proxy) injects the token on every API request to your GitLab host, at the network boundary outside the sandbox.

## Self-managed GitLab

Self-managed GitLab instances are supported when reachable from the public internet. In the **Connect GitLab** form, open the **Advanced** tab and add your instance's hostname under **Allowed websites**; `gitlab.com` is preset for GitLab SaaS. In an Anthropic-hosted environment, an instance on a private network without a public address can't be connected.

## Verify GitLab access

* GitLab appears on the **Claude's connectors** tab, and its page's **Access from** table lists the token, with where it applies under **Used at**.
* In a channel where GitLab applies, `@Claude what can you access from this channel?` returns GitLab.
* In that same channel, ask Claude to list the open issues in one of your GitLab projects. Claude returns them without prompting for credentials.

## Related resources

* [Connect GitLab](/docs/claude-tag/admins/connections/gitlab): the credential field reference and how GitLab differs from GitHub
* [Give Claude access](/docs/claude-tag/admins/add-connections): the full connector and bundle reference
* [Configure GitHub access](/docs/claude-tag/admins/configure-github): the GitHub App path, which is different