# Customize Claude Tag
Source: https://claude.com/docs/claude-tag/admins/customize

Claude Tag is customized per channel and workspace (a scope), not per user. See what admins set in claude.ai, what anyone can change from the channel, and what stays fixed.

Claude Tag's behavior is shaped by four layers, each set in a different place:

| Layer | What it is | Who sets it | Where |
| :- | :- | :- | :- |
| **Connectors** | The systems Claude can reach and the credentials it uses for each (GitHub, Drive, Datadog, your APIs) | Owner or [Claude Tag admin](/docs/claude-tag/admins/restrict-access#delegate-claude-tag-administration); a [channel manager](/docs/claude-tag/admins/restrict-access#delegate-channel-setup-to-channel-managers) for their assigned channels | The **Claude's connectors** tab and [bundles](/docs/claude-tag/admins/add-connections) under **Claude's access**, or the channel's Configure page for a channel manager |
| **Plugins and skills** | Instructions that teach Claude how to use a tool or follow a process. A plugin bundles one or more [skills](https://code.claude.com/docs/en/skills). | Owner or [Claude Tag admin](/docs/claude-tag/admins/restrict-access#delegate-claude-tag-administration); channel members can add plugins to their channel unless an admin restricts editing | The **Skills and plugins** tab under **Claude's access**, a [bundle](/docs/claude-tag/admins/add-connections#attach-plugins), a [skills repository](/docs/claude-tag/admins/skills-repo), or the channel's Configure page |
| **Custom instructions** | Standing guidance read in every session at a scope (team conventions, output formats). Outranks channel memory. | Owner for any scope; [Claude Tag admin](/docs/claude-tag/admins/restrict-access#delegate-claude-tag-administration) for workspace and channel scopes; channel members for the channel scope, from the [Configure page](/docs/claude-tag/users/good-habits#configure-claude-for-a-channel) | [Per-scope instructions](/docs/claude-tag/admins/attach-to-scope#add-custom-instructions) |
| **Channel memory** | Facts Claude saves while working in a channel | Anyone in the channel | By [telling Claude](/docs/claude-tag/users/memory) |

Connectors and plugins decide what Claude *can do*; instructions and memory shape *how it does it*.

## Settings admins control

Access and organization-wide behavior are set at [`claude.ai/admin-settings/claude-tag`](https://claude.ai/admin-settings/claude-tag), per scope (a scope is a channel, a workspace, or your whole organization), so the same agent can work differently in different channels. Each scope has its own page on the **Channels** tab under **Claude's access**, and the **Slack** page there covers your whole organization. Most controls below need the Owner role or, on the Enterprise plan, the [**Claude Tag Admin** permission](/docs/claude-tag/admins/restrict-access#delegate-claude-tag-administration); the [permissions table](/docs/claude-tag/admins/restrict-access#permissions-by-role) lists each action and who can take it.

| Setting | What it does | More |
| :- | :- | :- |
| Custom instructions | Standing guidance read in every session on a scope, like team conventions. Outranks channel memory. | [Add custom instructions](/docs/claude-tag/admins/attach-to-scope#add-custom-instructions) |
| How Claude participates | When Claude replies to a channel's messages. **How Claude participates** exists only on channels. Channel members can change it too, from Slack or the channel's Configure page, unless the scope's [**Channel member edits**](/docs/claude-tag/admins/attach-to-scope#restrict-who-can-set-channel-instructions) setting is **Block**. | [Turn automatic replies on or off](/docs/claude-tag/users/when-claude-responds#turn-automatic-replies-on-or-off) |
| Plugins | Bundles of skills that teach Claude how to use a specific tool | [Attach plugins](/docs/claude-tag/admins/add-connections#attach-plugins) |
| Connectors | Which systems Claude can reach from each channel | [Add a connector](/docs/claude-tag/admins/add-connections) |
| Model | Which Claude model handles sessions in a scope | [Choose the model for a scope](#choose-the-model-for-a-scope) |
| Auto mode allow rules | Actions pre-approved in a scope's sessions that Claude's permission checker would otherwise flag or stop | [Auto mode allow rules](#auto-mode-allow-rules) |
| Environment | Which cloud environment a scope's sessions run in | [Configure the environment for a scope](#configure-the-environment-for-a-scope) |
| Enable Claude Tag | Turns Claude on or off in a scope. On the **Slack** page, the switch is labeled **Respond in all channels** or **Respond in channels** | [Turn Claude Tag on or off and set the version for a scope](/docs/claude-tag/admins/workspaces#turn-claude-tag-on-or-off-and-set-the-version-for-a-scope) |
| Claude Tag version | Sets the version for a scope: **New**, or **Inherit** on a workspace or channel. **Legacy (disabled)** can't be selected, and where a scope is still set to it, a channel mention gets [a notice or no reply](/docs/claude-tag/admins/restrict-access#migrate-from-the-earlier-claude-in-slack) instead of an answer | [Turn Claude Tag on or off and set the version for a scope](/docs/claude-tag/admins/workspaces#turn-claude-tag-on-or-off-and-set-the-version-for-a-scope) |

### Claude Tag connectors are separate from personal connectors

An Owner or a [Claude Tag admin](/docs/claude-tag/admins/restrict-access#delegate-claude-tag-administration) configures Claude Tag connectors, plugins, and skills, and they apply per scope. They are separate from the personal connectors, skills, or MCP servers an individual user has set up in their own claude.ai or Claude Desktop account. A user's personal connectors are not part of a channel's configuration, and the channel's connectors are not listed among that user's personal connectors in claude.ai. Claude can [use a user's personal connectors in a channel](/docs/claude-tag/concepts/personal-connectors) for that user's own tasks, after the user allows it. That work runs with the user's permissions and is recorded under their name. Projects in claude.ai are separate too. Claude doesn't read a Project's instructions or knowledge in Slack, and a channel can't be pointed at a Project. Put standing guidance for a channel in its [custom instructions](/docs/claude-tag/admins/attach-to-scope#add-custom-instructions).

To give Claude access to a tool that isn't in the **Add a connector** list, including a custom MCP server, see [Connect a service that isn't in the list](/docs/claude-tag/admins/connections/custom).

## Change behavior from the channel

Everything in the table below is open to channel members, with no admin involved.

| To change | Say something like | More |
| :- | :- | :- |
| How Claude formats output | "remember for this channel: post reports as a table" | [Memory](/docs/claude-tag/users/memory) |
| How chatty Claude is | "ask before posting anything longer than a screen" | [Memory](/docs/claude-tag/users/memory) |
| When Claude follows a thread | "stay quiet in this thread unless someone tags you" | [Control when Claude Tag responds](/docs/claude-tag/users/when-claude-responds) |
| What Claude does on a schedule | "every morning at 9, post a digest of open threads" | [Set up routines](/docs/claude-tag/users/proactivity) |
| What Claude remembers | "what do you remember about this channel?" then correct it | [Memory](/docs/claude-tag/users/memory) |

Changes in the table above are saved to channel memory; verify one stuck by asking what it remembers.

Members can also tailor how Claude works in the channel from its Configure page on claude.ai. The **Configure** link in the footer of any Claude reply in the channel opens it, and if a member sends [`@Claude !configure`](/docs/claude-tag/users/commands#get-the-link-to-configure-a-channel) in the channel, Claude replies with a link to it. Anyone in the channel who is also a member of your Claude organization can edit settings for that channel there, unless an admin has [restricted editing to admins](/docs/claude-tag/admins/attach-to-scope#restrict-who-can-set-channel-instructions). The **Channel instructions** field on that page holds standing guidance that outranks memory. See [configure Claude for a channel](/docs/claude-tag/users/good-habits#configure-claude-for-a-channel).

The Configure page also shows the channel's resolved access. Its **Tools and access** tab lists the channel's resolved connections and any allowed domains. Members can see those lists but not change them there. The same tab's **Plugins** card lists the plugins available to Claude in the channel; members can add plugins there unless an admin has [restricted editing to admins](/docs/claude-tag/admins/attach-to-scope#restrict-who-can-set-channel-instructions). The card groups plugins **Added by your admin**, which members can't remove, separately from plugins **Added by members**, which members can remove. The Configure page's **Scheduled tasks** tab lists the channel's [routines](/docs/claude-tag/users/proactivity) with each one's schedule, status, and last run.

On the Enterprise plan, an Owner can name [channel managers](/docs/claude-tag/admins/restrict-access#delegate-channel-setup-to-channel-managers) for a channel, and so can a [Claude Tag admin](/docs/claude-tag/admins/restrict-access#delegate-claude-tag-administration) whose role also sets **Identity & Access** to **Can manage**. Channel managers set the channel's default model, repositories, connections, and plugins from the same page.

## Choose the model for a scope

The **Model** setting sets the model new channel sessions in a scope start on. For your whole organization, it's the **Model** row on the main [`claude.ai/admin-settings/claude-tag`](https://claude.ai/admin-settings/claude-tag) page. For a workspace or channel, it's on the **General** tab of that scope's page on the **Channels** tab under **Claude's access**. The options are the models your organization allows, such as Opus and Sonnet models, regardless of any individual member's own model access. The picker also lists model families. A scope set to a family option starts sessions on the newest model of that family your organization allows, and moves to a newer one when your organization gets it, without you changing the setting.

A workspace or channel without its own setting shows **Inherit** and takes the model from its parent, and a channel's setting overrides its workspace's. The line under the setting names the model the scope uses and which scope it comes from.

To keep sessions on a model you chose, set a specific model in the organization's **Model** row rather than leaving it unset; every scope without an override then follows it.

When you change the setting, new sessions start on the new model. A thread already underway switches to it at the next message anyone posts there, unless someone in that thread has already had Claude switch models. The footer of each Claude reply in Slack names the model that handled it, so you can confirm what a scope is running.

Channel members can also change the model from Slack. Asking Claude in a thread switches that thread, and asking it to make a model the channel default changes this setting for the channel, unless the scope's [Channel member edits](/docs/claude-tag/admins/attach-to-scope#restrict-who-can-set-channel-instructions) setting is **Block**. See [choose the model Claude Tag uses](/docs/claude-tag/users/models).

### Models your organization allows

On the Team plan, Claude Tag doesn't apply the [`availableModels` allowlist](https://code.claude.com/docs/en/model-config#restrict-model-selection) from your Claude Code [server-managed settings](https://code.claude.com/docs/en/server-managed-settings), and on the Enterprise plan it applies the allowlist in only some organizations.

* **Where the allowlist doesn't apply**: Claude offers your organization's full Claude Tag model list, both when someone asks it to switch and in the model selector for direct messages. It starts sessions on a scope's **Model** setting without checking that model against the allowlist. The **Model** picker in admin settings still lists only allowed models.
* **Where the allowlist applies**: sessions in a channel run as the [agent identity](/docs/claude-tag/concepts/agent-identity) you provisioned and without your server-managed settings. When someone in a channel asks Claude to switch models, Claude may decline a model outside the allowlist, though that check doesn't always run. In one-to-one direct messages from a member whose linked Claude account belongs to your organization, Claude runs on that member's own account, which receives your allowlist; see [Restrict model selection](https://code.claude.com/docs/en/model-config#restrict-model-selection) for what happens to a model the allowlist blocks.

In either case, Claude Tag offers only the models it supports, so a model your allowlist includes can be absent in Slack.

On the Enterprise plan, turning a model off for the whole organization on your **Models** page removes it from the lists in Slack, and Claude declines requests to switch to it. If you turn off the model a scope's **Model** setting names, Claude still starts sessions there on a fallback model that's still on, and declines only when every fallback is off too. The footer of the first reply names the model that served it.

Claude also relies on these models in Slack even when no scope's **Model** setting names them. On the Enterprise plan, keep them turned on under **Model access** on your [**Models**](https://claude.ai/admin-settings/models) page:

* **Claude Sonnet 5**: in channel sessions and routines, a permission checker reviews each action Claude is about to take, and that checker runs on Claude Sonnet 5. While the model is off, the checker blocks actions it would otherwise allow, such as API calls, unless an [auto mode allow rule](#auto-mode-allow-rules) names them.
* **Claude Opus 5**: tasks that use a member's [personal connectors](/docs/claude-tag/concepts/personal-connectors#admin-controls-for-personal-connectors) go through checks that run on Claude Opus 5, whichever model the member's thread runs on. While the model is off, Claude declines those tasks.

### Allow fast mode

[Fast mode](/docs/claude-tag/users/models#run-a-thread-in-fast-mode) gives a thread faster output at a higher cost per token. Claude in Slack and Claude Code share one fast mode setting, so turning it on allows fast mode in both. The setting is off by default on the Team and Enterprise plans.

To allow fast mode, an Owner goes to [**Organization settings > Claude Code**](https://claude.ai/admin-settings/claude-code) and turns on the **Fast mode** toggle under **Capabilities**. Fast mode draws from usage credits, so also turn those on at [**Organization settings > Usage**](https://claude.ai/admin-settings/usage). For an organization billed through AWS Marketplace, the toggle is locked.

Turning the toggle on has these effects in Slack:

* **Speed**: every session starts at standard speed until someone turns fast mode on for it, and no per-channel setting starts sessions in fast mode
* **Who turns it on**: any member who can message Claude in a channel can turn fast mode on for a thread there by sending [`@Claude !fast`](/docs/claude-tag/users/commands#turn-fast-mode-on-or-off)
* **Model**: when a thread is on a model other than Opus, such as Sonnet, `!fast` moves it to the newest Opus model among the [models your organization allows](#models-your-organization-allows), and the thread stays on that model after `!fast off`
* **Cost**: a channel thread in fast mode bills to your organization like other [channel work](/docs/claude-tag/admins/set-spend-limit#how-claude-tag-usage-is-billed), at the [fast mode rates](https://code.claude.com/docs/en/fast-mode#understand-the-cost-tradeoff)

## Configure the environment for a scope

Claude runs every channel session in a sandbox that starts with a standard set of tools. When a channel's work needs something that sandbox doesn't have, such as a language runtime, a database client, a set of environment variables, or broader web access, give the channel an environment. An environment is an [organization-shared cloud environment](https://code.claude.com/docs/en/cloud-environments#organization-shared-environments): you create it once, then choose it on a scope, meaning a channel, a workspace, or the **Slack** page for your whole organization. Both steps take an Owner; a [channel manager](/docs/claude-tag/admins/restrict-access#delegate-channel-setup-to-channel-managers) can't change a channel's environment.

### Decide what goes in the environment

An environment carries a setup script, environment variables, and a network access level. Not everything a channel needs belongs there, so match each need to its place before you create one:

| What the channel needs | Where to put it |
| :- | :- |
| A tool installed before Claude starts, such as a runtime or a database client | The environment's setup script, a Bash script whose installs are on disk before Claude starts work |
| A value every session should see, such as a deployment target or a feature flag | The environment's environment variables, as `KEY=value` pairs, one per line |
| Web access without a credential | The environment's network access level; see [broad web access through the environment](/docs/claude-tag/admins/add-connections#broad-web-access-through-the-environment) |
| An API key, token, or other credential | A [connector](/docs/claude-tag/admins/add-connections), never an environment variable |
| Setup for one repository, such as installing its dependencies | That repository's `CLAUDE.md`; see [install project dependencies](/docs/claude-tag/admins/configure-github#install-project-dependencies) |

Keep credentials out of environment variables because every session on the environment reads them and Claude can print them. A connector stores the credential outside the sandbox and attaches it to matching requests at the network layer. [Agent Proxy](/docs/claude-tag/concepts/agent-identity#agent-proxy) describes how. A connector in a bundle also travels with that bundle, so you choose channel by channel which sessions can use it. Repository-specific setup goes in `CLAUDE.md` so the people who maintain the repository keep it current. Claude reads it when it starts work in that repository.

### Create the environment and choose it on a scope

Creating the environment and choosing it on a scope happen on two different admin pages. Choose it on a channel to change only that channel's sessions, on a workspace to cover every channel in the workspace where you haven't chosen one, or on the **Slack** page to cover every workspace. To cover only channels whose names match a pattern, such as `inc-*`, [use a channel rule](/docs/claude-tag/admins/attach-to-scope#set-the-environment-for-channels-by-name), which goes ahead of the setting on the workspace or **Slack** page it's for.

**1. Create the environment**

From the **Cloud environments** page in [admin settings](https://claude.ai/admin-settings), add an [organization-shared environment](https://code.claude.com/docs/en/cloud-environments#organization-shared-environments) and fill in its setup script, environment variables, and network access level.

**2. Set the scope's environment**

Go to [**Claude's access > Channels**](https://claude.ai/admin-settings/claude-tag?access=channels) and open the scope's page (**Slack** for the whole organization). On its **Advanced** tab, pick the environment in **Environment** under **Sessions**.

**3. Confirm the environment in a new thread**

Start a fresh thread in the channel and ask Claude to use what you added, such as running the tool your setup script installed. Threads already underway keep the environment they started on, so an existing thread won't show the change.

> [!WARNING]
>
> If you choose a [self-hosted environment](https://code.claude.com/docs/en/self-hosted-environments), give each session its own container. Run each runner process in a fresh container or VM that's destroyed when the process exits, with `--capacity 1` and the default `--drain-grace-sec 0`, and don't reuse a filesystem between runner restarts.
>
> Shared containers leave behind session transcripts and Claude Tag memory, including memory from private channels and [group DMs](/docs/claude-tag/users/group-dms). A later session on the same container or disk can read and change them. To prevent this risk, Anthropic strongly recommends one fresh container or VM per session, as described in [Harden your deployment](https://code.claude.com/docs/en/self-hosted-environments-deploy#harden-your-deployment).

### Which environment a channel's sessions use

When a session starts, Claude uses the first environment it finds, in this order. It skips the channel rule steps in [conversations that don't use rules](/docs/claude-tag/admins/attach-to-scope#which-sessions-use-an-environment-set-by-name), such as Slack Connect channels, and when the setting a rule would replace is a self-hosted environment that's limited to some members or deleted:

1. The channel's **Environment** setting. A public code channel (a Slack channel dedicated to one piece of work) without its own uses the setting of the channel it was started from.
2. The environment of a [channel rule](/docs/claude-tag/admins/attach-to-scope#set-the-environment-for-channels-by-name) on the workspace that matches the channel's name
3. The workspace's **Environment** setting
4. The environment of a channel rule for all workspaces that matches the channel's name
5. The **Environment** setting on the **Slack** page
6. The [organization's default environment](https://code.claude.com/docs/en/cloud-environments#the-default-environment), which an Owner chooses under **Cloud sessions** at [`claude.ai/admin-settings/claude-code`](https://claude.ai/admin-settings/claude-code)

A channel rule doesn't replace a self-hosted environment that's limited to some members. If that's the workspace's or **Slack** page's setting that a matching channel would otherwise use, new sessions start there. A rule doesn't replace that setting when its self-hosted environment has been deleted either, so new sessions can't start until you change the setting.

If you haven't chosen an environment on a scope, its picker shows **Organization default**, but sessions there may still run on an environment you chose in a channel rule, on the workspace, or on the **Slack** page. In a channel where Claude runs with [channel-only access](/docs/claude-tag/admins/restrict-access#how-channel-only-works) because a guest is present, sessions run on the standard environment regardless of these settings. If a channel's sessions aren't on the environment you expect, see [channel sessions use the wrong environment](/docs/claude-tag/admins/troubleshooting#channel-sessions-use-the-wrong-environment-or-can%E2%80%99t-find-one).

## Auto mode allow rules

Sessions run in [auto mode](https://code.claude.com/docs/en/permission-modes#eliminate-prompts-with-auto-mode), where Claude's permission checker reviews each action Claude is about to take and can flag or stop it. When you add an auto mode allow rule to a scope, you pre-approve one action in that scope's sessions, so Claude runs it there without the checker stopping it. The checker keeps reviewing every other action.

A rule is a plain sentence that describes work you approve in the scope, such as "Deploying to our staging cluster from a session in this channel is a normal, approved workflow." To add one:

1. Go to [**Claude's access > Channels**](https://claude.ai/admin-settings/claude-tag?access=channels) and open the page of the scope you want to change: **Slack** for the whole organization, a workspace, or a channel.
2. Open the page's **Advanced** tab and find **Auto mode allow rules** under **Sessions**.
3. Select **Add rule** and write the rule as one plain sentence.

The rules list has three properties:

* **Limits:** a scope holds up to 50 rules, and each rule can be up to 1,024 characters
* **Inheritance:** rules you set on a workspace or on the [**Slack** page](/docs/claude-tag/admins/attach-to-scope#how-scopes-inherit) (the organization-wide root) carry down to the channels beneath, the way [custom instructions](/docs/claude-tag/admins/attach-to-scope#custom-instructions) stack. A channel's own rules add to those and never replace them, so put a rule on a single channel's scope to pre-approve an action there without changing any other channel.
* **Access:** you edit the list with the same admin access as the scope's other **Advanced** settings

> [!WARNING]
>
> Once you add an allow rule, Claude runs the actions it names in every channel the scope covers without anyone approving them in the moment. Keep each rule narrow: name the tool, the action, and the environment it allows, and put rules that unlock sensitive systems on the narrowest scope that needs them.

## Name, handle, and avatar of the Claude app

The Claude app's name, @-handle, and avatar in Slack are the same in every workspace; there is no rename or rebrand setting.

## Related resources

* [Settings map](/docs/claude-tag/concepts/settings-map): every settings surface, including spend limits and personal connectors
* [What Claude Tag remembers](/docs/claude-tag/users/memory): how channel instructions are stored, shared, and corrected
* [Good habits for working with Claude Tag](/docs/claude-tag/users/good-habits): phrasings that make recurring output consistent
* [How agent identity works](/docs/claude-tag/concepts/agent-identity): why access is set per channel