# What the Claude Slack app can access
Source: https://claude.com/docs/claude-tag/admins/for-slack-admins

What the Claude app reads and posts in Slack, the OAuth scopes it requests, and what installing it does not grant. Written for the Slack admin approving the install.

You're approving the Claude app install for someone who's setting up Claude Tag. This page covers what the app can do in your Slack workspace. The rest of setup happens on their side, in the Claude console; you don't need a Claude account.

## Where Claude reads and posts

Claude reads and posts only in channels it has been added to, and in direct messages. Any workspace member who opens a direct message with Claude receives its welcome message, whether or not they've linked a Claude account. Installing the app does not add it to any channel.

A member can add Claude to a channel in any of these ways:

* Invite it with `/invite @Claude` in the channel
* Select **Add to channel** on a channel Claude suggests in a direct message. Claude's welcome message, the introduction it posts when a member first opens a direct message with it, suggests public channels this way.
* Select **Approve and post** on a message Claude drafts in a direct message for a public channel it isn't a member of. When the member approves, Claude posts the message and joins that channel. [What Claude can do in other channels](/docs/claude-tag/concepts/how-it-works#what-claude-can-do-in-other-channels) covers the flow.
* Select a channel in a weekly suggestion message. About once a week, Claude sends the person who connected the workspace a direct message that suggests public channels to add it to. That person can stop the suggestions from any of those messages.

Claude picks the channels to suggest from public channel names, topics, and purposes, and from public-channel search. Claude doesn't join a channel to evaluate it.

A Claude organization Owner can also set [auto-join channel patterns](/docs/claude-tag/admins/restrict-access#block-or-auto-join-channels-by-name), so Claude joins a public channel whose name matches when the channel is created or renamed. When an Owner adds a [channel-name prefix for on-call](/docs/claude-tag/admins/setup-oncall#channels-claude-joins), Claude also joins matching public channels that already exist.

When a member selects **Add to channel** or **Approve and post**, picks a channel in a suggestion message, or an auto-join pattern matches, Claude adds itself to that channel using its `channels:join` scope. Slack's audit log records the join as the Claude app, with no inviter shown; neither the member's selection nor the matched pattern is visible in Slack's log. If you see a join in the audit log that no one can explain, a member selected one of these buttons or an auto-join pattern matched. Outside these paths, Claude does not join channels on its own.

Reading a channel's full history requires being added there. Workspace search can surface public-channel content, the same as any app with the search scope.

In a Slack Connect channel (shared with another company), Claude answers only where an Owner or a Claude Tag admin of your Claude organization has [turned it on](/docs/claude-tag/admins/restrict-access#slack-connect-channels), and then with [limited access](/docs/claude-tag/admins/restrict-access#what-access-claude-has-in-a-slack-connect-channel).

## Requested scopes

The app requests bot scopes for reading and posting in channels it's a member of, reactions, files, canvases, user lookup, and public-channel search. Slack's install consent screen shows the full current list; treat that as the canonical reference, since the set can change between releases.

Two scopes a Slack admin commonly asks about:

* `channels:join` lets Claude add itself to a public channel when a member selects one of its suggested-channel buttons, when a member approves a message it drafted in a direct message for that channel, or when the channel's name matches an [auto-join channel pattern](/docs/claude-tag/admins/restrict-access#block-or-auto-join-channels-by-name) an admin set. It cannot join private channels this way.
* `users:read.email` lets Claude read a member's profile email. Claude uses it for checks such as the email domain when a member connects their Claude account. It does not connect accounts; a member still runs the Connect step in Slack.

## What installing does not grant

Credentials for GitHub, Google Drive, a data warehouse, or anything else are provisioned separately by an Owner or a [Claude Tag admin](/docs/claude-tag/admins/restrict-access#delegate-claude-tag-administration) of the Claude organization and live on Anthropic's side rather than in Slack.

It responds when @-mentioned, and may respond to other messages it judges warrant a reply.

## After you install

Post `@Claude connect` in any channel with no other text, or send `connect` on its own in a direct message with Claude, and give the code it returns to whoever asked you to install. That code is what pairs your workspace to their Claude organization; it expires after 15 minutes.

Pick a channel that belongs to just your workspace. Claude can decline to reply in [guest and shared channels](/docs/claude-tag/admins/troubleshooting#guest-and-shared-channels).

## If you uninstall the app

Uninstalling the Claude app from your workspace removes it from Slack and deletes the workspace's Claude data on Anthropic's side, the same way [disconnecting the workspace](/docs/claude-tag/admins/workspaces#revoke-a-pairing) from the Claude console does. What Claude posted in Slack, such as messages, canvases, and files, stays in Slack under your workspace's own retention settings.

On Enterprise Grid, this applies when the app was installed on an individual workspace and you uninstall it there. If the Grid is connected to Claude and an org-wide installation also includes that workspace, Claude keeps working there and the data might not be deleted. To have it deleted, ask a Slack Org Owner or Org Admin to remove the workspace from the org-wide installation before you uninstall. To keep it, leave the workspace's own installation in place. Removing an org-wide installation, from the whole grid or from one of its workspaces, doesn't delete data on its own; to delete it, ask an Owner of the Claude organization to disconnect the Grid in its Claude Tag settings.

## Related resources

* [Security and data handling](/docs/claude-tag/concepts/security-and-data): where credentials are stored and what leaves your workspace
* [Pair your Slack workspace](/docs/claude-tag/admins/setup-overview#pair-your-slack-workspace): what the Claude organization's Owner does with the code you send