# Use Claude Tag at a healthcare organization
Source: https://claude.com/docs/claude-tag/admins/healthcare

Claude Tag is not covered by Anthropic's Business Associate Agreement. Configure it so protected health information never reaches a channel, direct message, or tool Claude can read: limit Claude to approved channels, turn off direct messages, and connect only PHI-free tools. Also covers what to do if PHI is posted where Claude can read it.

Claude Tag, the Claude app that works in your Slack channels, is not covered by Anthropic's Business Associate Agreement (BAA). A healthcare organization can use it for work that doesn't involve protected health information (PHI) by configuring it so that PHI never enters a channel, direct message, or connected tool that Claude can read.

If your Claude organization has the [HIPAA configuration](https://support.claude.com/en/articles/17318731) applied to Claude Code (local mode) and Cowork (local mode), Claude Tag isn't available in that organization. [Plan and organization requirements](#plan-and-organization-requirements) describes the alternative.

This page is for the Claude organization's Owners and the compliance lead deciding where Claude works. It describes how to configure Claude Tag so PHI stays out of Claude's reach. It is not legal advice. Review your setup with your legal and compliance teams before you turn Claude on.

## What Claude can read in Slack

Claude reads Slack with the same visibility a member of your workspace has. In a Slack workspace connected to your Claude organization, Claude can:

* Read and post in the channels it has been added to
* Search every public channel by keyword, including public channels it hasn't been added to. [No admin setting turns this search off](/docs/claude-tag/admins/restrict-access#controls-that-aren%E2%80%99t-available). An Owner can [limit it to channels Claude is in](/docs/claude-tag/admins/restrict-access#limit-which-channels-claude-can-search).
* Read a private channel only after someone in that channel invites it

Claude never searches private channels. In a [Slack Connect channel](/docs/claude-tag/admins/restrict-access#slack-connect-channels), one your workspace shares with another company, Claude replies only where an Owner or a Claude Tag admin of your Claude organization has turned it on, and then with [limited access](/docs/claude-tag/admins/restrict-access#what-access-claude-has-in-a-slack-connect-channel).

For a healthcare organization, the rule that follows is to keep PHI out of every public channel in the connected workspace, not only the channels where Claude responds, because Claude's keyword search reaches all of them by default. Keep PHI out of any private channel Claude has been invited to as well.

For how Claude's work in each thread is isolated, how connection credentials are held, and where network traffic can go, see [Security and data handling](/docs/claude-tag/concepts/security-and-data).

## Plan and organization requirements

Limiting Claude to approved channels needs an [Enterprise plan](https://claude.com/pricing), in addition to the [general prerequisites for Claude Tag](/docs/claude-tag/admins/setup-overview). The Enterprise plan has a [setting that turns Claude on or off for an individual channel](/docs/claude-tag/admins/workspaces#turn-claude-tag-on-or-off-and-set-the-version-for-a-scope).

Claude Tag [isn't available in a Claude organization](/docs/claude-tag/concepts/security-and-data) that has any of these:

* Zero Data Retention (ZDR)
* Customer-managed encryption keys
* The HIPAA configuration applied to Claude Code (local mode) and Cowork (local mode)

Ask your account team about creating a separate Claude organization without those policies and connecting your Slack workspace to the separate organization instead.

## Limit Claude to PHI-free channels

An Owner turns Claude off everywhere by default, turns it on only in channels approved as PHI-free, turns off direct messages, and blocks channel names that signal PHI. Every setting in these steps is at [`claude.ai/admin-settings/claude-tag`](https://claude.ai/admin-settings/claude-tag), and the workspace and channel settings are on the **Channels** tab under **Claude's access**.

**1. Turn Claude off by default**

Go to [**Claude's access > Channels > Slack**](https://claude.ai/admin-settings/claude-tag/channels/slack) and turn off the **Respond in all channels** switch at the top of the **General** tab. [Limit Claude Tag to specific channels](/docs/claude-tag/admins/restrict-access#limit-claude-tag-to-specific-channels) has the full procedure.

**2. Reset workspaces and channels that have their own setting**

A workspace's or channel's own **Enable Claude Tag** setting takes precedence over the **Slack** page, so a workspace or channel switched on during an earlier pilot keeps Claude active there. On the **Channels** tab, open each workspace's and channel's page that has its own setting, and click the **Use inherited setting** link under its switch.

**3. Turn Claude on in each approved channel**

On the **Channels** tab, open the approved channel's page and turn on its **Enable Claude Tag in this channel** switch. If the channel isn't listed on the **Channels** tab, [set it up](/docs/claude-tag/admins/attach-to-scope#attach-to-a-channel) first.

**4. Turn off direct messages**

On the same [`claude.ai/admin-settings/claude-tag`](https://claude.ai/admin-settings/claude-tag) page, select **Edit** on the **Direct messages** row and turn off the [**Allow direct messages** toggle](/docs/claude-tag/admins/restrict-access#allow-or-disable-direct-messages). Claude is then reachable only in channels.

**5. Block channel names that signal PHI**

Go to [**Claude's access > Channels > Slack**](https://claude.ai/admin-settings/claude-tag/channels/slack), open the **Advanced** tab, and under **Channels** add the naming patterns your workspace uses for clinical or patient channels to **Blocked channel patterns**, for example `*-patient-*`. Claude won't read or respond in a matching channel even if someone invites it, except in [some Enterprise Grid setups](/docs/claude-tag/admins/restrict-access#blocked-patterns-on-an-enterprise-grid). See [Block or auto-join channels by name](/docs/claude-tag/admins/restrict-access#block-or-auto-join-channels-by-name).

Any member of the workspace can still invite `@Claude` to a channel that isn't approved. Claude stays silent there, and an @-mention gets a notice that Claude is disabled in that channel instead of a reply.

Only an Owner of your Claude organization or a [Claude Tag admin](/docs/claude-tag/admins/restrict-access#delegate-claude-tag-administration) can change the **Respond in all channels** switch or an **Enable Claude Tag** switch, and only an Owner can change the **Allow direct messages** toggle. Give the **Claude Tag Admin** permission only to people you trust to approve a channel as PHI-free.

## Connect only PHI-free tools

In a channel, Claude signs in to tools outside Slack only through Claude Tag connectors. The first credential you add for a service from the **Claude's connectors** tab is on in every workspace and channel as soon as you save it. To give it narrower reach, see [where a new connector applies](/docs/claude-tag/admins/add-connections#add-a-connection) before you add a connector.

For a healthcare organization, apply these rules when deciding what to connect:

* Connect only tools that never hold PHI, such as your code host, issue tracker, and internal documentation
* Leave electronic health record systems, clinical systems, and patient communication tools unconnected
* Treat email and calendar as PHI-bearing unless your compliance team has confirmed otherwise, and leave them unconnected until then
* Add connectors inside bundles, and add each bundle to the approved channels that need it, not to the **Slack** page (whose settings apply to every channel in every connected workspace), so a connector never reaches a channel it wasn't reviewed for

Members' own claude.ai connectors, such as their email or calendar, are a separate path to tools outside Slack. In a one-to-one direct message from a member who has connected a Claude account, Claude works on that member's own Claude account and can use those connectors, so keep the **Allow direct messages** toggle off as described in [Limit Claude to PHI-free channels](#limit-claude-to-phi-free-channels). In channels, Claude can [use a member's own connectors for that member's requests](/docs/claude-tag/concepts/personal-connectors) after the member allows it, and no organization setting turns off personal connectors in channels entirely. These controls apply:

* **Block a connector for everyone.** A connector you restrict for your organization on the [**Connectors** admin page](https://claude.ai/admin-settings/connectors) stays restricted when Claude uses a member's connectors in a channel.
* **Require human review.** On the Enterprise plan, go to [`claude.ai/admin-settings/claude-tag`](https://claude.ai/admin-settings/claude-tag), select the **Personal connectors** tab under **Claude's access**, and turn on **Require human review of every message that uses personal connectors**, so a member reviews every result before it posts to the channel.
* **Treat the rest as PHI-bearing.** Include members' remaining claude.ai connectors in the tools that must stay PHI-free.

## Train your workspace and monitor approved channels

Settings keep Claude out of unapproved channels and tools. They don't stop a person from typing PHI where Claude can read it. Train everyone in the workspace that patient information never goes in a public channel, in a channel Claude has been added to, or in a tool Claude is connected to. Run your data loss prevention tooling on the approved channels to catch mistakes.

## What Claude Tag stores

Anthropic stores two things for the conversations Claude works in. The first is a transcript of each conversation, which includes everything Claude read while working. The second is the memory notes Claude keeps for each channel.

Claude keeps separate notes for each channel. From a public channel it can also save workspace notes, and those inform its replies in every channel in the workspace. Notes from a private channel stay in that channel's own store and aren't read anywhere else.

Anyone in a channel can ask Claude what it remembers there and tell it to correct or delete a note. An Owner can view, edit, and delete the memory notes of the workspace or of a channel. Go to [**Claude's access > Channels**](https://claude.ai/admin-settings/claude-tag?access=channels), open the workspace's page (or a channel's page, when that channel has memory of its own), open its **⋯** menu, and select **View memory files**. The **Memory** tab of the [**Activity** page](/docs/claude-tag/admins/audit) opens the same files.

By default, your Slack conversations with Claude aren't used to train Anthropic's models. Anthropic's [model training policy](https://privacy.anthropic.com/en/articles/7996885-how-do-you-use-personal-data-in-model-training) describes when data is used. Claude Tag data is kept until one of the admin actions in [Data lifecycle and deletion](/docs/claude-tag/concepts/data-lifecycle) deletes it. If a retention period for sessions has been set for your organization, see [How long data is kept](/docs/claude-tag/concepts/data-lifecycle#how-long-data-is-kept).

For the full list of what is stored and what each admin action deletes, see [Data lifecycle and deletion](/docs/claude-tag/concepts/data-lifecycle) and [What Claude Tag remembers](/docs/claude-tag/users/memory).

## If PHI is posted where Claude can read it

Anthropic keeps a transcript of each conversation Claude works in, including the messages Claude read. Deleting a message in Slack doesn't remove it from a transcript that already includes it. If PHI is posted in a channel where Claude is turned on, in any public channel of the connected workspace, or in a private channel Claude has been invited to:

1. Report it to your organization's HIPAA privacy officer and follow your incident process.
2. Delete the message in Slack.
3. If the message was posted in a channel where Claude is turned on, have an Owner delete that channel's transcripts and memory immediately by [removing the channel's scope](/docs/claude-tag/concepts/data-lifecycle#delete-data-or-request-deletion). On the **Channels** tab under **Claude's access**, open the channel's page and choose **Remove this scope** from its **⋯** menu, if the menu lists it.
4. If that channel is public, have an Owner also check the workspace's memory, because workspace notes Claude saved from that channel are stored with the workspace and aren't deleted with the channel's scope. On the **Channels** tab, open your workspace's page, choose **View memory files** from its **⋯** menu, and delete any note that contains the information. Deleting a note removes it from what Claude reads in every channel right away.
5. Email [privacy@anthropic.com](mailto:privacy@anthropic.com) to request deletion of the data Claude Tag retained that the admin controls in steps 3 and 4 don't delete, including the workspace's stored memory and any transcript in another channel whose session found the message through search. Include the workspace, the channel, and the time of the message.

Removing a channel's scope also turns Claude off in that channel, because the channel then inherits the off setting from the **Slack** page. To turn Claude back on later, [set the channel up again](/docs/claude-tag/admins/attach-to-scope#attach-to-a-channel) on the **Channels** tab and turn on its **Enable Claude Tag in this channel** switch.

## Related resources

* [Restrict where Claude Tag operates](/docs/claude-tag/admins/restrict-access): every control that narrows where Claude responds and who can use it
* [Security and data handling](/docs/claude-tag/concepts/security-and-data): sandbox isolation, credential handling, and network egress
* [Data lifecycle and deletion](/docs/claude-tag/concepts/data-lifecycle): what Anthropic stores and how to delete it