# Manage bundles with the API
Source: https://claude.com/docs/claude-tag/admins/manage-bundles-api

Create a Claude Tag bundle from your own systems, add credentials, allow or block domains, and attach the bundle to a Slack channel.

With the Claude Tag API, your own systems can create a [bundle](/docs/claude-tag/concepts/glossary#bundle), add what Claude needs to it, and attach it to a Slack channel. For example, an approval workflow can give a team's channel its tools, and a secrets manager can rotate a credential.

The API is in beta and available to organizations on a Claude Enterprise plan. For channel and workspace settings, see [Manage channels with the API](/docs/claude-tag/admins/manage-channels-api). For a bundle's repositories and plugins, see the [Claude Tag API guide](https://platform.claude.com/docs/en/manage-claude/claude-tag-api).

## Get an API key

Only your organization's primary owner can create the key, in [**Organization settings > API**](https://claude.ai/admin-settings/api-access). Give it the `read:claude_tag` and `write:claude_tag` scopes, and save it in the `ANTHROPIC_API_KEY` environment variable, which the examples on this page read.

> [!WARNING]
>
> A key with the `write:claude_tag` scope can change credentials and network access that people added in claude.ai. Limit who holds one.

## Create a bundle

Send a name. You can also send a `description` and `instructions` for Claude:

```bash theme={null}
curl -X POST \
  "https://api.anthropic.com/v1/organizations/claude_tag/bundles" \
  -H "content-type: application/json" \
  -H "x-api-key: $ANTHROPIC_API_KEY" \
  -H "anthropic-version: 2026-10-21" \
  -H "anthropic-beta: experimental-claude-tag-2026-10-21" \
  -d '{
    "display_name": "Support tools",
    "description": "Billing and status lookups for the support team"
  }'
```

The response holds the bundle's `id`. Save it as `BUNDLE_ID` for the other examples:

```json theme={null}
{
  "type": "bundle",
  "id": "capp_011CZkZjLP1cWxj5EtMmdgbq",
  "display_name": "Support tools",
  "description": "Billing and status lookups for the support team",
  "instructions": null,
  "created_at": "2026-12-20T17:04:11Z",
  "updated_at": "2026-12-20T17:04:11Z"
}
```

The new bundle is empty and applies nowhere. Two bundles can have the same name, so if the request times out or returns a `5xx` error, wait a minute and [list your bundles](#endpoints) before you send it again.

### Rename a bundle

Send the new name to the bundle's URL. You can change `description` and `instructions` the same way, and fields that you leave out keep their values:

```bash theme={null}
curl -X POST \
  "https://api.anthropic.com/v1/organizations/claude_tag/bundles/$BUNDLE_ID" \
  -H "content-type: application/json" \
  -H "x-api-key: $ANTHROPIC_API_KEY" \
  -H "anthropic-version: 2026-10-21" \
  -H "anthropic-beta: experimental-claude-tag-2026-10-21" \
  -d '{"display_name": "Support and billing tools"}'
```

## Add a credential

A credential lets Claude call a service without seeing the secret. [Agent Proxy](/docs/claude-tag/concepts/agent-identity#agent-proxy) adds it to Claude's requests to the hosts that you list. This example sends an API key from the `BILLING_API_KEY` environment variable:

```bash theme={null}
curl -X POST \
  "https://api.anthropic.com/v1/organizations/claude_tag/bundles/$BUNDLE_ID/credentials" \
  -H "content-type: application/json" \
  -H "x-api-key: $ANTHROPIC_API_KEY" \
  -H "anthropic-version: 2026-10-21" \
  -H "anthropic-beta: experimental-claude-tag-2026-10-21" \
  -d @- <<EOF
{
  "display_name": "Billing API",
  "allowed_hosts": ["billing.example.com"],
  "auth": {
    "type": "bearer",
    "headers": [
      {"name": "Authorization", "value": "Bearer $BILLING_API_KEY"}
    ]
  }
}
EOF
```

The response holds the credential's `id`, which you need to change it later, and never the secret. To limit the credential to some paths, also send `path_prefixes`, such as `["/v1/invoices/"]`.

> [!WARNING]
>
> Anyone who can work with Claude where the bundle applies can have Claude use the credential. Give the secret only the access that Claude needs.

### Credential types

Set `auth.type` to one of these types, and put its fields beside it in `auth`:

| Type | Use it for | Fields |
| :- | :- | :- |
| `bearer` | An API key or token in an HTTP header | `headers`, a list of objects with a `name` and a `value` |
| `basic` | A username and password | `username`, `password` |
| `gcp_service_account_key` | A Google Cloud service account | `key` (the JSON key file's text), `scope`, and optionally `subject` |
| `oauth2_jwt_bearer` | A private key for the OAuth 2.0 JWT bearer flow | `private_key`, `token_endpoint`, `issuer`, `audience`, and optionally `subject`, `scope`, and `jwt_lifetime_seconds` |

Send `key` and `private_key` as JSON strings. In a request like the one above, `"key": $(jq -Rs . key.json)` converts the file.

Other types, such as OAuth sign-ins, are read-only in the API. You can list them, but you [add, change, and delete them in claude.ai](/docs/claude-tag/admins/add-connections#create-a-bundle).

### Rotate a secret

Before you rotate a secret, read the credential and check its hosts and settings, because someone might have changed them. Then send the new secret with the credential's `id` as `CREDENTIAL_ID`. For a `bearer` credential, send every header that it needs, because the new list replaces the old one:

```bash theme={null}
curl -X POST \
  "https://api.anthropic.com/v1/organizations/claude_tag/bundles/$BUNDLE_ID/credentials/$CREDENTIAL_ID" \
  -H "content-type: application/json" \
  -H "x-api-key: $ANTHROPIC_API_KEY" \
  -H "anthropic-version: 2026-10-21" \
  -H "anthropic-beta: experimental-claude-tag-2026-10-21" \
  -d @- <<EOF
{
  "auth": {
    "type": "bearer",
    "headers": [
      {"name": "Authorization", "value": "Bearer $NEW_BILLING_API_KEY"}
    ]
  }
}
EOF
```

Claude starts using the new secret within about a minute. Wait a few minutes before you revoke the old one at the service.

## Allow or block a domain

A domain entry lets Claude reach a service that needs no credential, or blocks requests to a host. This example allows a status page:

```bash theme={null}
curl -X POST \
  "https://api.anthropic.com/v1/organizations/claude_tag/bundles/$BUNDLE_ID/domains" \
  -H "content-type: application/json" \
  -H "x-api-key: $ANTHROPIC_API_KEY" \
  -H "anthropic-version: 2026-10-21" \
  -H "anthropic-beta: experimental-claude-tag-2026-10-21" \
  -d '{
    "match": {"hosts": ["status.example.com"]},
    "action": {"type": "allow"}
  }'
```

To block the host instead, set `action.type` to `block`. These fields in `match` narrow or widen an entry:

| Field | What it lists | Default for allow | Default for block |
| :- | :- | :- | :- |
| `hosts` | Hosts, such as `example.com`, or `*.example.com` for its subdomains | Required | Required |
| `methods` | HTTP methods | `GET`, `HEAD`, `OPTIONS` | Every method |
| `ports` | Port numbers | `443` | Every port |
| `path_patterns` | Regular expressions for the path, such as `^/docs/` | Every path | Every path |

> [!WARNING]
>
> * **An allow entry can take access away.** If the channel's environment already allows the host, the entry limits Claude to the entry's methods and paths. By default, that stops `POST` requests.
> * **A block entry doesn't cover every request.** Claude's fetch tool and plain HTTP requests follow the [environment's network access](/docs/claude-tag/admins/add-connections#broad-web-access-through-the-environment) instead.

## Attach the bundle to a channel

Find the channel's `id` with the workspace and channel IDs that Slack shows:

```bash theme={null}
curl \
  "https://api.anthropic.com/v1/organizations/claude_tag/slack_channels?slack_workspace_id=T01ABCD2EFG&slack_channel_id=C05HJKL6MNP" \
  -H "x-api-key: $ANTHROPIC_API_KEY" \
  -H "anthropic-version: 2026-10-21" \
  -H "anthropic-beta: experimental-claude-tag-2026-10-21"
```

If `data` is empty in the response, [set up the channel](/docs/claude-tag/admins/manage-channels-api#set-up-a-channel) first. Then attach the bundle with the `id` from `data`:

```bash theme={null}
curl -X POST \
  "https://api.anthropic.com/v1/organizations/claude_tag/bundles/$BUNDLE_ID/targets" \
  -H "content-type: application/json" \
  -H "x-api-key: $ANTHROPIC_API_KEY" \
  -H "anthropic-version: 2026-10-21" \
  -H "anthropic-beta: experimental-claude-tag-2026-10-21" \
  -d '{
    "type": "slack_channel",
    "slack_channel_id": "slch_011CZkZmRt4vNq8sHbYw2KdX"
  }'
```

To check the result, ask `@Claude what can you access from this channel?` in a new thread there.

## Endpoints

Each path starts with `https://api.anthropic.com/v1/organizations/claude_tag`. Lists return 20 items by default. To get the next page, send the response's `next_page` value as the `page` parameter.

| Request | What it does |
| :- | :- |
| `GET /bundles` | Lists your bundles |
| `POST /bundles` | Creates a bundle |
| `GET /bundles/{bundle_id}` | Reads a bundle's name, description, and instructions |
| `POST /bundles/{bundle_id}` | Changes a bundle's name, description, or instructions |
| `GET /bundles/{bundle_id}/credentials` | Lists a bundle's credentials |
| `POST /bundles/{bundle_id}/credentials` | Adds a credential |
| `GET /bundles/{bundle_id}/credentials/{id}` | Reads a credential, without its secret |
| `POST /bundles/{bundle_id}/credentials/{id}` | Updates a credential |
| `DELETE /bundles/{bundle_id}/credentials/{id}` | Deletes a credential and its secret, which you can't undo |
| `GET /bundles/{bundle_id}/domains` | Lists a bundle's domain entries |
| `POST /bundles/{bundle_id}/domains` | Adds a domain entry |
| `GET /bundles/{bundle_id}/domains/{id}` | Reads a domain entry |
| `POST /bundles/{bundle_id}/domains/{id}` | Updates a domain entry |
| `DELETE /bundles/{bundle_id}/domains/{id}` | Deletes a domain entry |
| `GET /bundles/{bundle_id}/targets` | Lists the channels and workspaces that a bundle is attached to |
| `POST /bundles/{bundle_id}/targets` | Attaches a bundle to a channel or workspace |
| `DELETE /bundles/{bundle_id}/targets/{id}` | Detaches a bundle. The `id` is the one that attaching it returned. |

You delete a bundle in claude.ai.

## Errors

Some errors have a code in `error.details.error_code`, and this table lists the common ones:

| Error | What to do |
| :- | :- |
| `404` with no code | Check the IDs and the `anthropic-beta` header. Without that header, every endpoint returns `404`. |
| `api_key_scope_missing` | Use a key with the scope that the request needs: `read:claude_tag` for `GET`, and `write:claude_tag` for `POST` and `DELETE`. |
| `credential_auth_required` | Send the secret too. An update needs it when it adds a host or changes a setting in `auth`. |
| `credential_host_restricted` | One of your bundles blocks the host. Leave the host out, or check why it's blocked before you change that entry. Some entries can be changed only in claude.ai. |
| `credential_read_only`, `domain_read_only` | Make the change in claude.ai. |
| `bundle_on_call`, `bundle_attachment_not_supported` | Change this bundle in claude.ai. |
| `bundle_limit_exceeded` | Your organization has 400 or more bundles. Delete one in claude.ai. |

Some organizations can't make all of these changes, such as ones that use customer-managed encryption keys or store their data outside the US. Ask your Anthropic account team what yours can change.

## Related resources

* [Claude Tag API guide](https://platform.claude.com/docs/en/manage-claude/claude-tag-api): repositories, plugins, rate limits, and Terraform
* [Manage channels with the API](/docs/claude-tag/admins/manage-channels-api): turn Claude on or off in a channel, and change its settings
* [Give Claude access](/docs/claude-tag/admins/add-connections): the same setup in claude.ai
* [Attach bundles to workspaces and channels](/docs/claude-tag/admins/attach-to-scope): how bundles combine