# Manage channels with the API
Source: https://claude.com/docs/claude-tag/admins/manage-channels-api

Turn Claude Tag on or off in a Slack channel, set its instructions and model, and check which settings apply, from your own systems.

With the Claude Tag API, your own systems can set up Slack channels for Claude and change their settings. For example, an approval workflow can turn Claude on in each channel that it approves.

The API is in beta and available to organizations on a Claude Enterprise plan. To give a channel tools and credentials, see [Manage bundles with the API](/docs/claude-tag/admins/manage-bundles-api).

## Get an API key

Only your organization's primary owner can create the key, in [**Organization settings > API**](https://claude.ai/admin-settings/api-access). Give it the `read:claude_tag` and `write:claude_tag` scopes, and save it in the `ANTHROPIC_API_KEY` environment variable, which the examples on this page read.

> [!WARNING]
>
> A key with the `write:claude_tag` scope can also change credentials and network access, and delete a channel's data. Limit who holds one.

## Set up a channel

Send the workspace and channel IDs that Slack uses, with any [settings](#channel-settings) that you want. Both IDs are in the channel's address when you open Slack in a browser, such as `https://app.slack.com/client/T01ABCD2EFG/C05HJKL6MNP`. If the first ID there starts with `E`, open Slack with the workspace's own URL to see the one that starts with `T`.

```bash theme={null}
curl -X POST \
  "https://api.anthropic.com/v1/organizations/claude_tag/slack_channels" \
  -H "content-type: application/json" \
  -H "x-api-key: $ANTHROPIC_API_KEY" \
  -H "anthropic-version: 2026-10-21" \
  -H "anthropic-beta: experimental-claude-tag-2026-10-21" \
  -d '{
    "slack": {
      "workspace_id": "T01ABCD2EFG",
      "channel_id": "C05HJKL6MNP"
    },
    "settings": {
      "enabled": true,
      "instructions": "Answer in the language of the question."
    }
  }'
```

The response holds the channel's `id`, which starts with `slch_`. Save it as `CHANNEL_ID` for the other examples. If the channel is already set up, the request applies your settings and returns the same channel, so it's safe to repeat.

This request doesn't add Claude to the channel in Slack. Someone in the channel still does that. For a private channel, add Claude in Slack first.

### Turn Claude on only in approved channels

To turn Claude off in every other channel, start in claude.ai:

1. An Owner opens the [**Slack** page](https://claude.ai/admin-settings/claude-tag/channels/slack) in Claude Tag settings and turns off the switch at the top of the **General** tab. The switch at the top of Claude Tag settings is different, and turns Claude off in approved channels too.
2. They [reset each workspace and channel that has its own setting](/docs/claude-tag/admins/restrict-access#limit-claude-tag-to-specific-channels), because those stay on.
3. Your approval system sets up each approved channel with `enabled` set to `true`.

One-to-one DMs, channels with guests, and shared channels need more than these steps. See [Limit Claude Tag to specific channels](/docs/claude-tag/admins/restrict-access#limit-claude-tag-to-specific-channels) for each.

## Change a channel's settings

Send only the settings that you want to change. This example turns Claude off in the channel:

```bash theme={null}
curl -X POST \
  "https://api.anthropic.com/v1/organizations/claude_tag/slack_channels/$CHANNEL_ID" \
  -H "content-type: application/json" \
  -H "x-api-key: $ANTHROPIC_API_KEY" \
  -H "anthropic-version: 2026-10-21" \
  -H "anthropic-beta: experimental-claude-tag-2026-10-21" \
  -d '{"settings": {"enabled": false}}'
```

In a channel shared across Enterprise Grid workspaces, [use other controls](/docs/claude-tag/admins/restrict-access#limit-claude-in-a-channel-shared-across-workspaces) to keep Claude out.

### Channel settings

You can send these in `settings`:

| Setting | What it controls |
| :- | :- |
| `enabled` | Whether Claude is on: `true` or `false` |
| `instructions` | Guidance that Claude reads in every session, up to 8,192 characters |
| `model` | The [model](https://platform.claude.com/docs/en/models/overview) that new sessions start on |
| `environment_id` | The [environment](/docs/claude-tag/admins/customize#configure-the-environment-for-a-scope) that sessions run in |
| `guest_policy` | What Claude does [while a Slack guest is in the channel](/docs/claude-tag/admins/restrict-access#restrict-guest-channels), and in channels shared with another company: `{"type": "restrict"}`, `{"type": "channel_only"}`, or `{"type": "allow"}` |
| `reply_mode` | [When Claude replies](/docs/claude-tag/users/when-claude-responds): `{"type": "automatic"}`, `{"type": "mention_only"}`, `{"type": "always_awake"}`, or `{"type": "thread"}` |

To go back to the value from the workspace or the **Slack** page, send `null`. You can't clear `reply_mode`, so send `{"type": "automatic"}` instead. Some values aren't available in every channel or organization.

## Check which settings apply

A channel also gets settings from its workspace and from the **Slack** page. To see the result, add `include_inherited=true`:

```bash theme={null}
curl \
  "https://api.anthropic.com/v1/organizations/claude_tag/slack_channels/$CHANNEL_ID?include_inherited=true" \
  -H "x-api-key: $ANTHROPIC_API_KEY" \
  -H "anthropic-version: 2026-10-21" \
  -H "anthropic-beta: experimental-claude-tag-2026-10-21"
```

In the response, `settings` holds the values that apply, and `sources` shows where each one comes from.

## Find a channel's ID

If you didn't save a channel's `id`, look it up with the IDs that Slack uses:

```bash theme={null}
curl \
  "https://api.anthropic.com/v1/organizations/claude_tag/slack_channels?slack_workspace_id=T01ABCD2EFG&slack_channel_id=C05HJKL6MNP" \
  -H "x-api-key: $ANTHROPIC_API_KEY" \
  -H "anthropic-version: 2026-10-21" \
  -H "anthropic-beta: experimental-claude-tag-2026-10-21"
```

The channel is in `data`, which is empty if the channel isn't set up. To list every channel that's set up in the workspace, leave out `slack_channel_id`.

## Remove a channel

To keep Claude out of a channel, set `enabled` to `false` instead of removing it. A removed channel goes back to the workspace's settings, which can turn Claude on again.

> [!WARNING]
>
> Removing a channel can't be undone. It deletes the channel's settings, bundle attachments, sessions, transcripts, memory, routines, and artifacts in Claude Tag. It doesn't change the channel in Slack.

Turn Claude off in the channel first, and then remove it:

```bash theme={null}
curl -X DELETE \
  "https://api.anthropic.com/v1/organizations/claude_tag/slack_channels/$CHANNEL_ID" \
  -H "x-api-key: $ANTHROPIC_API_KEY" \
  -H "anthropic-version: 2026-10-21" \
  -H "anthropic-beta: experimental-claude-tag-2026-10-21"
```

## Endpoints

Each path starts with `https://api.anthropic.com/v1/organizations/claude_tag`. Lists return 20 items by default. To get the next page, send the response's `next_page` value as the `page` parameter, until `next_page` is `null`.

| Request | What it does |
| :- | :- |
| `GET /slack_channels` | Lists a workspace's channels, or finds one |
| `POST /slack_channels` | Sets up a channel |
| `GET /slack_channels/{id}` | Reads a channel's settings |
| `POST /slack_channels/{id}` | Changes a channel's settings |
| `DELETE /slack_channels/{id}` | Removes a channel, which you can't undo |
| `GET /slack_workspaces` | Lists your workspaces |
| `GET /slack_workspaces/{id}` | Reads a workspace's settings |
| `POST /slack_workspaces/{id}` | Changes a workspace's settings, which its channels inherit |

A workspace takes the same settings as a channel, except `reply_mode`.

## Errors

Some errors have a code in `error.details.error_code`, and this table lists the common ones:

| Error | What to do |
| :- | :- |
| `404` with no code | Check the IDs and the `anthropic-beta` header. When you set up a channel, also check that Claude's Slack app is installed and can see the channel. |
| `api_key_scope_missing` | Use a key with the scope that the request needs: `read:claude_tag` for `GET`, and `write:claude_tag` for `POST` and `DELETE`. |
| A code that starts with `slack_channel_set_up_` | The channel was set up, but your settings weren't saved. Correct them and send the request again. |
| `slack_channel_enabled` | Set `enabled` to `false` before you remove the channel. |
| `compliance_configuration_restricted` | Your organization can't make this change, for example because it uses zero data retention. |

## Related resources

* [Claude Tag API guide](https://platform.claude.com/docs/en/manage-claude/claude-tag-api): every setting in detail, rate limits, and Terraform
* [Manage bundles with the API](/docs/claude-tag/admins/manage-bundles-api): give a channel tools, credentials, and network access
* [Customize Claude Tag](/docs/claude-tag/admins/customize): the same settings in claude.ai