# Migrate from the earlier Claude in Slack
Source: https://claude.com/docs/claude-tag/admins/migrate-from-earlier

Claude Tag replaces the earlier per-user Claude in Slack app in place. See what changes, what stays, how to set the version, and what existing users notice.

If your organization already used the earlier Claude in Slack, including [Claude Code in Slack](https://code.claude.com/docs/en/slack), [Claude Tag](https://claude.com/product/tag) replaces it. Your existing Slack app and `@Claude` handle stay, and no data migrates. What changes is who Claude acts as and who sets it up.

> [!NOTE]
>
> If your Team plan organization has the single [**Respond in channels** switch](/docs/claude-tag/admins/workspaces#turn-claude-tag-on-or-off-on-the-team-plan), it has no **Claude Tag version** controls and there is nothing to migrate.

## Switch your workspace to Claude Tag

**1. Connect the workspace in the Claude console**

Open [`claude.ai/admin-settings/claude-tag`](https://claude.ai/admin-settings/claude-tag). If your workspace isn't paired, run [setup](/docs/claude-tag/admins/setup-overview); otherwise you're already on Claude Tag. Once paired, channels and linked-user DMs answer with the New version by default; no per-channel action is needed.

**2. Check for channels still on Legacy**

Pairing defaults every workspace and channel to **New**, so this is usually quick.

1. Go to [**Claude's access > Channels**](https://claude.ai/admin-settings/claude-tag?access=channels). A workspace or channel set to Legacy shows **legacy Claude in Slack** in the **Changes from defaults** column.
2. Open each one, and on its **Advanced** tab set **Claude Tag version** to **New**.
3. The **Slack** row never shows that marker, so also go to [**Claude's access > Channels > Slack**](https://claude.ai/admin-settings/claude-tag/channels/slack) and set **Claude Tag version** on its **Advanced** tab to **New** if it shows **Legacy (disabled)**.

**3. Give Claude its connections**

The New version starts with no access of its own. GitHub repositories and other connections do not carry over from individual users' linked accounts, so code requests in a switched channel have nothing to clone until you configure them. Follow the [setup overview](/docs/claude-tag/admins/setup-overview) to add connections, and [GitHub access](/docs/claude-tag/admins/configure-github) for code work specifically.

If your teams keep custom skills in a repository's `.claude/skills/` folder, those skills apply only in threads that have the repository. Add the repository to a [bundle](/docs/claude-tag/concepts/glossary#access-bundle) that applies to the channel, and have users name it in the first message. To give skills to every channel in a workspace or in all of Slack, add them through a [skills repository](/docs/claude-tag/admins/skills-repo).

**4. Tell your users**

Send them [Get started](/docs/claude-tag/users/getting-started). The visible change is that work now belongs to the channel; see [What existing users notice after the switch](#what-existing-users-notice-after-the-switch) below.

**You'll see:** the workspace under **Connected workspaces** on the **Slack** page, **New** as the **Slack** page's **Claude Tag version**, and no row on the **Channels** tab showing **legacy Claude in Slack**.

### If `@Claude` doesn't respond at all

On Enterprise Grid, an earlier install can lose its connection and stop responding in every workspace. See [Claude is silent everywhere on Enterprise Grid](/docs/claude-tag/admins/troubleshooting#claude-is-silent-everywhere-on-enterprise-grid) for the reinstall that refreshes it without uninstalling, then send `@Claude connect` again in a channel of that workspace and [pair the workspace](/docs/claude-tag/admins/setup-overview#pair-your-slack-workspace) with the new code.

> [!WARNING]
>
> The earlier Claude in Slack app, shown as **Legacy (disabled)** in the **Claude Tag version** setting, is retired.
>
> * **In a workspace paired with your Claude organization**: a mention in a channel that's still set to **Legacy (disabled)** gets [a notice or no reply](/docs/claude-tag/admins/restrict-access#migrate-from-the-earlier-claude-in-slack). To move the channel off **Legacy (disabled)**, open its page under [**Claude's access > Channels**](https://claude.ai/admin-settings/claude-tag?access=channels) and set **Claude Tag version** to **New** on its **Advanced** tab. If the channel inherits the setting, set **Claude Tag version** to **New** on the **Advanced** tab of its workspace's page instead.
> * **In a workspace that no organization has paired**: people who mention or message `@Claude` get a [reply that the workspace isn't set up](/docs/claude-tag/admins/troubleshooting#this-workspace-isn%E2%80%99t-set-up-for-claude-tag-yet) for Claude Tag.

## What stays the same

* The Slack app and the `@Claude` handle. Your existing Claude in Slack settings (allowed users, verified-domain restriction) carry over. If your earlier install predates a permission Claude now uses, `@Claude connect` says so when you pair; a Slack admin clicks the install link in that reply and approves the consent screen, which installs over the existing app. Otherwise no app-side action is needed.
* One-to-one direct messages still run on the user's own claude.ai account, the same way they did before. The shift to a shared identity applies to channels.
* Users who already linked their claude.ai account keep that connection. It is what powers their DMs.

## How Claude Tag differs from the earlier app

The earlier app linked each user's own claude.ai account, so it answered as that person and used their connectors. Claude Tag has one identity for the team, provisioned by an admin who also sets what it can reach in each channel.

| | Legacy (the earlier Claude in Slack) | New (Claude Tag) |
| :- | :- | :- |
| Identity | Each user links their own claude.ai account | One agent identity with org-level service credentials |
| Sessions | Spawned per request | One persistent session per thread, shared with the channel |
| Memory | None | Per-channel memory, plus workspace notes shared from public channels |
| Standing work | None | Routines and channel watching |
| Who sets it up | Each user, individually | An Owner, once |

You control each workspace and channel with an enable switch and a **Claude Tag version** setting on its page. Bundles only apply where the New version answers. See [Turn Claude Tag on or off and set the version for a scope](/docs/claude-tag/admins/workspaces#turn-claude-tag-on-or-off-and-set-the-version-for-a-scope) for both controls and where to set them.

## Two versions of the same Slack app

The earlier Claude in Slack and Claude Tag are two versions of the same `@Claude` Slack app, not two apps, so there is nothing to uninstall. If a workspace or channel is still on Legacy, open its page under [**Claude's access > Channels**](https://claude.ai/admin-settings/claude-tag?access=channels) and set **Claude Tag version** to **New** on its **Advanced** tab. **Inherit** works only when the workspace, or the **Slack** page above it, is set to **New**. A workspace or channel can't be switched to **Legacy (disabled)**, and one that's still on Legacy gets [a notice or no reply](/docs/claude-tag/admins/restrict-access#migrate-from-the-earlier-claude-in-slack) in channels instead of answers.

## What existing users notice after the switch

In channels, the visible difference is that work belongs to the channel, not to whoever asked. Anyone can reply in a thread to steer it, and the result stays where the team can see and pick it up. Code work is authored by the Claude GitHub App rather than as the requesting user.

A user who never linked a claude.ai account can now hand Claude work in channels, by default. Whether that stays open or narrows to organization members is the admin's [access restriction](/docs/claude-tag/admins/restrict-access#restrict-who-can-use-claude) setting.

## Related resources

* [Glossary: the earlier Claude in Slack](/docs/claude-tag/concepts/glossary#the-earlier-claude-in-slack): what each term meant in the old app versus now
* [Set up Claude Tag](/docs/claude-tag/admins/setup-overview): the new admin-side setup, since per-user setup no longer applies
* [Restrict where Claude Tag operates](/docs/claude-tag/admins/restrict-access): limit Claude to specific channels, for example during a pilot