# Network requirements
Source: https://claude.com/docs/claude-tag/admins/network-requirements

Claude Tag in an Anthropic-hosted environment reaches your services from Anthropic's published outbound IP addresses, over HTTP and HTTPS only.

If your sessions run in an Anthropic-hosted environment and a service you want to connect (a data warehouse, an internal API, a GitHub organization with an IP allow list) restricts access by source IP, add Anthropic's outbound IP addresses to its allowlist. For sessions behind a [self-hosted Agent Proxy](/docs/claude-tag/concepts/security-and-data#what-a-self-hosted-agent-proxy-sends-to-anthropic), check [where requests come from](#add-anthropic%E2%80%99s-outbound-ip-addresses-to-your-allowlist). Share this page with the team that manages the allowlist.

## Add Anthropic's outbound IP addresses to your allowlist

In an Anthropic-hosted environment, requests from Claude to your services originate from Anthropic's network. The addresses are on [Anthropic's list of outbound IP addresses](https://platform.claude.com/docs/en/api/ip-addresses#outbound-ip-addresses). Check it when you create the rule. When sessions run behind a [self-hosted Agent Proxy](/docs/claude-tag/concepts/security-and-data#what-a-self-hosted-agent-proxy-sends-to-anthropic), the requests that the proxy forwards come from your own network. Some requests, such as [GitHub traffic the proxy relays](/docs/claude-tag/concepts/security-and-data#github-traffic-the-proxy-relays), still come from Anthropic's network.

The addresses are shared across Anthropic services, and dedicated per-organization addresses aren't available, so the allowlist entries admit Anthropic's infrastructure as a whole. Your credential's [allowed websites](/docs/claude-tag/admins/add-connections#set-allowed-websites) are what scope which of *your* systems Claude can call. For GitHub, the repositories you granted to the channel do that scoping instead, except that git may still be able to clone public repositories you didn't grant; see [Network egress](/docs/claude-tag/concepts/security-and-data#network-egress).

> [!NOTE]
>
> If your Google Cloud project uses VPC Service Controls, an IP-based access level doesn't admit Claude's requests through a BigQuery connection or a Google Cloud identity. Add ingress rules for the [BigQuery connection](/docs/claude-tag/admins/connections/bigquery#allow-the-connection-through-a-vpc-service-controls-perimeter) or the [Google Cloud identity](/docs/claude-tag/admins/federated-access/gcp#allow-the-connection-through-a-vpc-service-controls-perimeter) instead.

## Internet reachability

> [!WARNING]
>
> A connected service that Claude reaches from an Anthropic-hosted environment must accept traffic from the internet (restricted by IP allowlist if you like). A service reachable only inside your private network can't be connected from that environment; private networking such as PrivateLink or VPC peering is not supported.

In an Anthropic-hosted environment, [Agent Proxy](/docs/claude-tag/concepts/agent-identity#agent-proxy) carries HTTP and HTTPS only. A service reachable only over another protocol, such as SSH or a database's native wire protocol, can't be connected; put an HTTP API in front of it instead.

## IP allowlist vs. allowed websites

The IP allowlist on your service and the [allowed websites](/docs/claude-tag/admins/add-connections#set-allowed-websites) on a connection are opposite sides of the same boundary:

| | IP allowlist | Allowed websites |
| :- | :- | :- |
| **Who configures it** | Your team, on your service | You, on the connection in Claude |
| **What it decides** | Which networks may reach the service | Which hosts a credential may be sent to |

## Events and webhooks

Events from connected services, like GitHub activity, are delivered directly to Anthropic, so there is no inbound listener to configure on your side.

## IP allowlist and tenant restrictions for your Claude organization

Your Claude organization's [IP allowlist](https://platform.claude.com/docs/en/manage-claude/ip-allowlist) and [tenant restrictions](https://support.claude.com/en/articles/13198485-enforce-network-level-access-control-with-tenant-restrictions), available on the Enterprise plan, don't cover the messages people send Claude in Slack. For the reason, see [Controls that aren't available](/docs/claude-tag/admins/restrict-access#controls-that-aren%E2%80%99t-available).

## Related resources

* [Add connections](/docs/claude-tag/admins/add-connections#set-allowed-websites): the allowed-websites setting (the other direction: what Claude is allowed to reach)
* [Allow a host without a credential](/docs/claude-tag/admins/add-connections#allow-a-host-without-a-credential): how hosts become reachable from a channel, including [allow-all egress](/docs/claude-tag/admins/add-connections#allow-all-hosts)
* [How agent identity works](/docs/claude-tag/concepts/agent-identity): how credentials are injected at the network boundary
* [Setup overview](/docs/claude-tag/admins/setup-overview): back to the console flow once the allowlist is in place