# Restrict where Claude Tag operates
Source: https://claude.com/docs/claude-tag/admins/restrict-access

Claude Tag responds only where it has been added and addressed. See who can invoke it, what changes in guest and Slack Connect channels, the per-scope version setting, how to limit it to chosen channels, how to delegate administration or a channel's setup, and how to quiet or remove it.

In channels, Claude Tag responds only where it's been added and addressed, and the controls on this page narrow that further. One-to-one DMs are a separate surface. A DM from a member who has connected a Claude account runs on that member's own account; see [how DMs differ from channels](/docs/claude-tag/concepts/agent-identity#direct-message-channels). A [DM from a member who hasn't](#direct-messages-from-members-without-a-claude-account) can bill to your organization. In a [group DM](#group-dms), the work bills to your organization.

> [!NOTE]
>
> Most controls on this page require the Owner role in your Claude organization; the [permissions table](#permissions-by-role) lists which actions a channel manager or a channel member can take. On the Enterprise plan, an Owner can delegate many of these controls through the [**Claude Tag Admin** permission](#delegate-claude-tag-administration).

## Control who can invoke Claude Tag

In channels where the app has been added, an @-mention guarantees a response; Claude may also respond to a message that doesn't mention it when it judges a reply is warranted, and once a thread is active it follows replies in that thread. By default, anyone in such a channel can address it. A single toggle narrows that to people in your Claude organization.

### Restrict who can use Claude

Go to [**Claude's access > Channels > Slack**](https://claude.ai/admin-settings/claude-tag/channels/slack) and open the **Advanced** tab. Under **Access**, a toggle controls who in your Slack workspace can use Claude at all; its label depends on your plan. You must be an Owner of your Claude organization to change it.

| Plan | Toggle | Off (default) | On |
| :- | :- | :- | :- |
| Enterprise | **Restrict to roles with Claude Tag access** | Anyone in the connected Slack workspace can use Claude, even without a Claude account | Only members whose role grants the **Claude Tag in Slack** capability can use Claude |
| Team | **Restrict to your organization** | Anyone in the connected Slack workspace can use Claude, even without a Claude account | Only Slack users with a Claude account in your organization can use Claude |

The toggle applies to channels and DMs alike. On the Team plan, the toggle doesn't always require sign-in in [Slack Connect channels](#who-can-use-claude-in-a-slack-connect-channel). While the toggle is off, a [DM from a member who hasn't connected a Claude account](#direct-messages-from-members-without-a-claude-account) can bill to your organization.

> [!NOTE]
>
> You may see the earlier three-option **Members** dropdown instead of the toggle. The **Access** group keeps the dropdown while your organization's stored choice matches neither toggle state. That happens for an Enterprise organization that previously chose **Open to any organization member** (now marked deprecated), and for a Team organization still restricted by role from an earlier Enterprise plan. Switch to one of the toggle's two states. The dropdown is then replaced by the toggle, and the deprecated option is no longer offered.

#### Require sign-in for members in unsupported regions

Messages reach Claude through Slack's servers, so Claude doesn't check where a sender is located. If your Slack workspace includes people outside the [supported countries and regions](https://www.anthropic.com/supported-countries), require sign-in. Anthropic restricts sign-in from unsupported regions.

Requiring sign-in applies to people in supported regions too. Anyone who sends Claude a request needs a connected Claude account that meets [your plan's requirement](#restrict-who-can-use-claude).

Go to [**Claude's access > Channels > Slack**](https://claude.ai/admin-settings/claude-tag/channels/slack), open the **Advanced** tab, and under **Access** make the change for your plan:

* **Enterprise**: turn on the **Restrict to roles with Claude Tag access** toggle. Each person then needs a connected Claude account in your organization and a role that grants **Claude Tag in Slack**.
* **Team**: turn on the **Restrict to your organization** toggle. Outside Slack Connect channels, each person then needs a connected Claude account in your organization. For Slack Connect channels, also [turn Claude off there](#who-can-use-claude-in-a-slack-connect-channel).

These limits apply after you turn on the toggle:

* **Location after sign-in**: Claude doesn't check where someone with a connected account sends a message from.
* **Reading and context**: people who haven't signed in can still read Claude's replies in channels they're in, and Claude can read their posts as context.
* **Apps, bots, and workflows**: the toggle covers messages people send themselves. Claude can still [reply to an app, bot, or workflow post](/docs/claude-tag/users/when-claude-responds#messages-from-other-apps-and-bots) that includes `@Claude`.

#### Restrict by role on Enterprise

Role restriction requires an Enterprise plan. Team plans don't have role-level control; turning on **Restrict to your organization** is the only restriction available there.

Restricting by role spans three console pages.

1. On the [**Slack**](https://claude.ai/admin-settings/claude-tag/channels/slack) page's **Advanced** tab, turn on **Restrict to roles with Claude Tag access** under **Access**.
2. On [`claude.ai/admin-settings/groups`](https://claude.ai/admin-settings/groups), create groups and add the relevant members.
3. On [`claude.ai/admin-settings/roles`](https://claude.ai/admin-settings/roles), create a custom role with the **Claude Tag in Slack** capability turned on or off, and choose which groups hold the role in the role editor.

Three rules govern how role restrictions resolve.

* **The toggle gates the capability.** The **Claude Tag in Slack** capability on a role has no effect until **Restrict to roles with Claude Tag access** is on. While the toggle is off, every member can use Claude regardless of what their role grants.
* **Built-in roles always grant access.** Every built-in role, including User, Owner, and Primary owner, grants **Claude Tag in Slack** automatically, so the restriction only blocks members on a custom role that doesn't grant it.
* **Any grant wins.** A member in more than one group keeps access if any of their roles grants it.

A member whose roles don't grant the capability is excluded everywhere Claude works, in three ways:

* **@-mentions and DMs get a private notice.** Claude doesn't act on the request. The member sees a notice only they can see, saying their role doesn't allow Claude Tag and to ask their admin for access.
* **Automatic replies skip them.** In channels where Claude responds without being tagged, a restricted member's messages never trigger a response.
* **Their thread replies aren't treated as requests.** In a thread an allowed member started, a restricted member's replies reach Claude marked as coming from someone who can't use it. Claude can read them as context and doesn't act on them.

On a Slack Enterprise Grid, each workspace follows the access settings of the Claude organization it's paired to. For a channel shared between workspaces that are paired to different organizations, see [Channels shared across workspaces in your Enterprise Grid](#channels-shared-across-workspaces-in-your-enterprise-grid).

### Restrict who can link a Claude account by email domain

On Enterprise plans, if your organization belongs to a parent enterprise organization, you see one more toggle in the same **Access** group on the **Slack** page's **Advanced** tab, **Restrict to your verified domains**. It needs an Owner to change. The check uses the enterprise's verified domains, which every organization under the enterprise shares.

When the toggle is on, a Slack user whose profile email isn't on one of the enterprise's verified domains can't link a Claude account to this organization; the sign-in is refused.

> [!WARNING]
>
> Turning this on in any one organization also stops Slack users on a verified domain from linking a Claude account to any organization outside the enterprise.

## Control where Claude Tag operates

The restriction toggle decides who can use Claude. The controls in this section decide where it works at all, scope by scope (a scope is a channel, a workspace, or your whole organization). Each scope has its own page under [**Claude's access > Channels**](https://claude.ai/admin-settings/claude-tag?access=channels), and the **Slack** page there holds the settings for your whole organization.

If the **Slack** page's **General** tab shows a **Respond in channels** switch rather than **Respond in all channels**, your organization has a [single on-or-off switch](/docs/claude-tag/admins/workspaces#turn-claude-tag-on-or-off-on-the-team-plan) in place of the per-scope switches and version settings. The other controls in this section work the same way either way.

### Quiet or remove Claude Tag

> [!NOTE]
>
> For a channel shared across workspaces in your Enterprise Grid, see [Limit Claude in a channel shared across workspaces](#limit-claude-in-a-channel-shared-across-workspaces).

Six ways to stop Claude Tag from responding, ordered from quietest to most complete:

1. **Ask it to stay quiet.** Saying "stay quiet in this thread unless tagged" stops Claude following an active thread.
2. **Remove it from the channel.** Run `/remove @Claude`. It can no longer read or post there.
3. **Turn off the scope's switch.**
   * **Stop Claude in one workspace or channel:** open the workspace's or channel's page on the **Channels** tab and turn off the **Enable Claude Tag in this workspace** or **Enable Claude Tag in this channel** switch at the top of its **General** tab. Claude stops responding in that scope even if someone invites it back; an @-mention gets a disabled notice instead of a reply, except in a Slack Connect channel, where Claude posts no notice. Only an Owner or a [Claude Tag admin](#delegate-claude-tag-administration) can change it.
   * **Stop Claude in every channel:** turn off the **Respond in all channels** switch at the top of the **Slack** page's **General** tab. Claude stops responding in every channel except in workspaces and channels whose own switch is on. If the **Slack** page shows **Respond in channels** instead, turning it off stops Claude in every channel of every connected workspace.
4. **Remove the channel's scope.** If the **⋯** menu on the channel's page lists **Remove this scope**, choose it. Claude deletes the channel's sessions, memory, routines, and published artifacts; see [what each action deletes](/docs/claude-tag/concepts/data-lifecycle#actions-in-claude). Where the channel's workspace has its own setting on, or has no setting of its own and the **Slack** page's setting is on, Claude keeps answering in the channel with the access it inherits from its workspace. To stop it answering in that case, run `/remove @Claude` first.
5. **Delete the bundle.** On the bundle's page, choose **Delete bundle** from its menu. This revokes its credentials everywhere it applied (the credentials are removed; memory, routines, and transcripts are not). If it was a channel rule's only bundle, the rule's [environment](/docs/claude-tag/admins/attach-to-scope#set-the-environment-for-channels-by-name) goes too. Running sessions may keep a revoked credential for a short window before the change propagates. An Owner or a [Claude Tag admin](#delegate-claude-tag-administration) can delete a bundle, except that only an Owner can delete one a [channel rule](/docs/claude-tag/admins/attach-to-scope#attach-a-bundle-to-channels-by-name) names.
6. **Uninstall the app.** This removes Claude from the workspace and deletes the workspace's Claude data the same way [disconnecting the workspace](/docs/claude-tag/admins/workspaces#revoke-a-pairing) does, with [an exception on Enterprise Grid](/docs/claude-tag/concepts/data-lifecycle#actions-in-slack).

To keep Claude out of channels by name ahead of time, add a [blocked channel pattern](#block-or-auto-join-channels-by-name) instead.

Steps 1–3 do not delete any data. Removing Claude from a channel stops it responding there; the channel's memory and routines stay on record, and re-adding Claude restores them.

If your organization has a [retention period for sessions](/docs/claude-tag/concepts/data-lifecycle#how-long-data-is-kept), a channel's sessions can still be deleted after these steps, once they've been inactive for longer than the period.

Steps 4 through 6, and disconnecting the workspace, each delete something different:

* **Remove the channel's scope (step 4):** deletes the channel's sessions, memory, routines, and published artifacts; see [what each action deletes](/docs/claude-tag/concepts/data-lifecycle#actions-in-claude).
* **Delete the bundle (step 5):** removes the credentials in that bundle. Memory, routines, and session transcripts stay.
* **Uninstall the app (step 6):** Anthropic deletes the workspace's Claude data, the same set as disconnecting the workspace, plus the app's installation credential; see [what each action deletes](/docs/claude-tag/concepts/data-lifecycle#actions-in-slack). On Enterprise Grid, this applies when the app was installed on an individual workspace and you uninstall it there. If the Grid is connected to Claude and an org-wide installation also includes that workspace, Claude keeps working there and the data might not be deleted. To have it deleted, ask a Slack Org Owner or Org Admin to remove the workspace from the org-wide installation before you uninstall. To keep it, leave the workspace's own installation in place.
* **[Disconnect the workspace](/docs/claude-tag/admins/workspaces#revoke-a-pairing)** at [`claude.ai/admin-settings/claude-tag`](https://claude.ai/admin-settings/claude-tag): Anthropic deletes the workspace's sessions and transcripts, memory, routines and artifacts, scopes, and members' account links, and the app stays installed so a workspace admin can pair again; see [what each action deletes](/docs/claude-tag/concepts/data-lifecycle#actions-in-claude). On Enterprise Grid, members' account links stay while another workspace in that Grid, or the Grid itself, is still connected to your organization.

Bundles belong to your organization, not to a workspace, so uninstalling or disconnecting keeps them; only the places they apply in that workspace go. To delete one channel's data while Claude stays in the workspace, remove that channel's scope (step 4) rather than uninstalling.

### Limit Claude Tag to specific channels

To let Claude respond only in channels you choose, for example during a pilot confined to one channel, turn off **Respond in all channels** on the **Slack** page, then turn on each chosen channel's **Enable Claude Tag in this channel** switch. Both pages are on the **Channels** tab under [**Claude's access**](https://claude.ai/admin-settings/claude-tag?access=channels). One-to-one DMs, guest channels, and shared channels need more than these switches; each gets its own treatment after the steps.

These steps need the per-scope switches. If the **Slack** page shows [**Respond in channels**](/docs/claude-tag/admins/workspaces#turn-claude-tag-on-or-off-on-the-team-plan) instead, you can't limit Claude this way. Use [blocked channel patterns](#block-or-auto-join-channels-by-name) to keep it out of specific channels.

**1. Turn Claude Tag off in every channel**

Go to [**Claude's access > Channels > Slack**](https://claude.ai/admin-settings/claude-tag/channels/slack) and turn off the **Respond in all channels** switch at the top of the **General** tab.

**2. Reset the scopes that override it**

Open each workspace's or channel's page that has its own setting. Its switch shows **Set for this workspace** or **Set for this channel** underneath. Click the **Use inherited setting** link beside that line. The scope then follows the off state on the **Slack** page.

**3. Switch each chosen channel back on**

On the **Channels** tab, find the channel with the search field; channels Claude was added to are already listed. If it isn't listed, set it up as described in [Attach to a channel](/docs/claude-tag/admins/attach-to-scope#attach-to-a-channel). Open the channel's page and turn on the **Enable Claude Tag in this channel** switch at the top of its **General** tab.

A channel's own setting wins over the off setting above it, so Claude responds in the chosen channels and nowhere else.

If someone invites the app into another channel afterward, Claude stays silent there. Mentioning `@Claude` in that channel gets a notice that Claude is disabled in the channel, not a reply. In a Slack Connect channel, Claude posts no notice.

Claude doesn't join a new channel that matches an [auto-join pattern](#block-or-auto-join-channels-by-name) while the channel's workspace follows the off state on the **Slack** page. To add a channel later, invite Claude to it in Slack and turn on its **Enable Claude Tag in this channel** switch at the top of the **General** tab on the channel's page.

One-to-one DMs, guest channels, and shared channels sit outside the per-scope switches:

* **One-to-one DMs.** The per-scope switches don't cover one-to-one DMs from members who have connected a Claude account. To close those off too, turn off the [**Allow direct messages**](#allow-or-disable-direct-messages) toggle. For members who haven't connected an account, see [Stop direct messages from members without a Claude account](#stop-direct-messages-from-members-without-a-claude-account).
* **Guest channels.** By default Claude is off in any channel that includes a Slack guest. If a chosen channel has guests, also set [**How should Claude work in channels with guests**](#restrict-guest-channels) to **Full access** or **Channel only** on its page's **Advanced** tab.
* **Shared channels.** A [channel shared across workspaces in your Enterprise Grid](#channels-shared-across-workspaces-in-your-enterprise-grid) takes its settings from the **Slack** page only and can't serve as a chosen channel. If a chosen channel is a [Slack Connect channel](#slack-connect-channels), one shared with another company, also set **How should Claude work in channels with guests** to **Channel only** or **Full access** on its page's **Advanced** tab.

The **Enable Claude Tag** switch covers [group DMs](#group-dms), and a group DM can't serve as a chosen channel. While the switch that covers a workspace is off, Claude doesn't answer in that workspace's group DMs.

To control who can use Claude in the allowed channels, turn on the [restriction toggle](#restrict-who-can-use-claude); to cap what a channel spends, [set a per-channel spend limit](#set-spend-limits).

### Block or auto-join channels by name

**Channel name rules** steer where Claude works by channel name instead of channel by channel. The rules sit on the **Advanced** tab of the **Slack** page and of each workspace's page under [**Claude's access > Channels**](https://claude.ai/admin-settings/claude-tag?access=channels), in the **Channels** group, as a **Blocked channel patterns** list and an **Auto-join channels** table:

* **Blocked channel patterns**: Claude won't read or respond in a channel whose name matches, even if someone invites it there, except in [some Enterprise Grid setups](#blocked-patterns-on-an-enterprise-grid). When it's added to or @-mentioned in a channel it's blocked from, it posts a notice that an admin has blocked it there, and otherwise stays silent. In a Slack Connect channel, it posts no notice.
* **Auto-join channels**: Claude joins a public channel whose name matches one of its patterns when the channel is created or renamed. Private channels still need an invite. To add Claude to an existing channel, invite it as usual.

> [!NOTE]
>
> An auto-join pattern doesn't turn Claude on in a channel, and Claude doesn't join a matching channel while the **Enable Claude Tag** switch that covers it is off. A new channel has no setting of its own, so it follows its workspace's setting or, when the workspace has none, the setting on the **Slack** page. To have Claude respond in a matching channel while it's off elsewhere, turn on that channel's own switch as described in [Limit Claude Tag to specific channels](#limit-claude-tag-to-specific-channels).

Each row of the **Auto-join channels** table is one pattern, added with **Add pattern**. A row can also carry [bundles](/docs/claude-tag/admins/attach-to-scope#attach-a-bundle-to-channels-by-name), which attach in every matching channel Claude is in; a row with no bundles is marked **Auto-join only**, and Claude joins matching channels whether or not a row carries bundles. A channel rule added with **Add a channel rule…** on the **Channels** tab shows up as a row here too. Editing the patterns or the bundles on a row needs an Owner of your Claude organization.

Removing a pattern row also detaches the row's bundles, and with them the [environment](/docs/claude-tag/admins/attach-to-scope#set-the-environment-for-channels-by-name) the pattern's rule sets. A row marked **Not auto-joined** shows a pattern that still has bundles attached but that the auto-join list no longer carries. Claude joins no new channels for it, but its bundles still attach in matching channels Claude is already in; remove the bundles from the row to end that.

A pattern is written in lowercase, like Slack channel names, plus two wildcards: `*` matches any run of characters and `?` matches exactly one. `inc-*` matches every channel whose name starts with `inc-`, and `*-confidential-*` matches any name containing `-confidential-`. The blocked list and the auto-join table each hold up to 50 patterns of up to 80 characters.

A blocked pattern takes priority over an auto-join pattern that matches the same channel. Each workspace inherits the patterns on the **Slack** page, and a workspace scope can add its own patterns but can't remove the organization's. On an Enterprise Grid, see [Blocked patterns on an Enterprise Grid](#blocked-patterns-on-an-enterprise-grid).

About once a week, Claude sends the person who connected the workspace a direct message suggesting public channels to add it to. To stop those messages, select **Stop these suggestions** in any of them.

#### Blocked patterns on an Enterprise Grid

When the app is [installed for the entire Slack organization](/docs/claude-tag/admins/workspaces#install-the-app-across-the-grid), you can rely on a blocked pattern in a channel that belongs to one workspace if all of these are true:

* The pattern is on the **Slack** page.
* The Grid is [paired with the `enterprise_` code](/docs/claude-tag/admins/workspaces#pair-an-enterprise-grid).
* No other Claude organization is paired to a workspace in the Grid.

If one of these isn't true, or you can't confirm it, don't rely on a blocked pattern alone. Add these controls in each channel Claude should stay out of:

* **Turn Claude off in the channel.** Open the channel's page on the **Channels** tab under [**Claude's access**](https://claude.ai/admin-settings/claude-tag?access=channels) and turn off the **Enable Claude Tag in this channel** switch at the top of its **General** tab. For a channel with no page yet, see [Set up a channel before Claude joins](/docs/claude-tag/admins/attach-to-scope#set-up-a-channel-before-claude-joins). If the **Slack** page shows [**Respond in channels**](/docs/claude-tag/admins/workspaces#turn-claude-tag-on-or-off-on-the-team-plan), you don't have this switch.
* **Take Claude out of the channel.** Run `/remove @Claude` in that channel. A member can [add Claude back](/docs/claude-tag/admins/for-slack-admins#where-claude-reads-and-posts).

For a channel shared across workspaces, or one created at the Grid organization level, see [Limit Claude in a channel shared across workspaces](#limit-claude-in-a-channel-shared-across-workspaces).

### Restrict guest channels

By default, Claude is disabled in any channel that includes a Slack guest. You can change this default per scope with the **How should Claude work in channels with guests** setting. It's in the **Access** group on the **Advanced** tab of the **Slack** page and of each workspace's and channel's page under [**Claude's access > Channels**](https://claude.ai/admin-settings/claude-tag?access=channels). It also decides whether Claude answers in [Slack Connect channels](#slack-connect-channels), where **Restrict** posts no notice. The setting has three values:

| Value | What Claude does in a channel that includes a guest |
| - | - |
| **Restrict** (default) | Doesn't reply. When someone mentions it, Claude posts a short notice that it doesn't respond in channels that include guests, with a link to this setting. |
| **Channel only** | Replies, but while a guest is present it runs with [channel-only access](#how-channel-only-works). The channel's own instructions still apply. |
| **Full access** | Replies with the full access the scope gives it. Bundles, connectors, and instructions from the workspace and from the **Slack** page apply, along with repositories, memory, and skills. |

A channel without its own value shows **Inherit** and takes the value from its workspace, or from the **Slack** page. An Owner or a [Claude Tag admin](#delegate-claude-tag-administration) can choose **Restrict** or **Channel only**. Only an organization Owner can choose **Full access** or set a scope back to **Inherit**. The setting applies to every guest channel the scope covers. To open one channel rather than a whole workspace, set it on the channel's own page.

Under every value, guests in the channel can read what Claude posts there.

Under **Restrict** and **Channel only**, Claude posts a short notice in the channel when the first guest joins a channel where it had been replying, saying how it responds while guests are present, and another when the last guest leaves, saying it's back to the channel's usual setup. Members don't have to work out from silence or a changed answer that the guest setting took effect. Claude doesn't post these notices in a channel shared across workspaces or with another company.

In any channel that includes a guest, even under **Full access**, Claude won't search the workspace, look up people or channels, or read channels other than the one it's in. The results could include content the guests can't see in Slack, which is also why Claude doesn't search private channels. To have Claude search, look someone up, or read another channel, ask from a channel without guests.

#### How Channel only works

Use **Channel only** to keep Claude available in a channel shared with contractors, clients, or agency partners without exposing the rest of the organization's setup to that conversation. While a guest is in the channel, Claude has:

* No [bundles](/docs/claude-tag/admins/attach-to-scope) inherited from the workspace or the organization. A bundle attached directly to the channel still applies.
* No connections inherited from the workspace or the organization. A connection set directly on the channel still applies.
* No repositories from the workspace or the organization.
* No instructions set on the workspace or the organization. Instructions set on the channel itself still apply.
* No memory other than this channel's own notes. Claude can read and change the [channel's notes](/docs/claude-tag/users/memory#channel-and-workspace-memory) at the request of anyone it answers, guests included. It can't read or save workspace notes while a guest is present.
* No [environment set on the scope](/docs/claude-tag/admins/customize#configure-the-environment-for-a-scope). The session runs on the standard environment, so the setup script, environment variables, and network access level of the environment you chose don't apply while a guest is present.

Claude decides which access applies when a conversation starts. When no guest is in the channel, new conversations get the same access as under **Full access**.

A conversation that was underway before the first guest joined doesn't keep its full access. The next message from a workspace member in that thread starts the conversation over with channel-only access. A guest who writes there before a member does gets the same notice as under **Restrict**.

The channel's [**Respond automatically**](/docs/claude-tag/users/when-claude-responds#turn-automatic-replies-on-or-off) setting works the same while a guest is present, and it's on by default. While it's on, messages from workspace members that don't mention Claude still reach it, and Claude may reply to some of them on its own. Outside the threads Claude is part of, a guest's messages that don't mention Claude reach it only as context, not as requests. To have Claude reply only to @-mentions and in threads it's already part of, turn **Respond automatically** off for that channel.

While a guest is present, Claude doesn't publish [artifacts](/docs/claude-tag/concepts/security-and-data#artifact-visibility), the web pages hosted on claude.ai. To have Claude publish a page, ask from a channel without guests.

A guest can talk to Claude by mentioning `@Claude` or by replying in a thread Claude is part of, and Claude answers them. A guest can't approve a tool or permission request, and can't restart, mute, fork, or stop the session. If a guest clicks approve, nothing is granted.

Treat a channel's instructions, and the instructions in any bundle attached directly to the channel, as visible to everyone in that channel, including guests. Under **Channel only**, Claude follows them in replies that guests can read and respond to. Treat the channel's notes as visible to guests as well. Claude can repeat or change what the notes say when a guest asks. A guest can also have Claude use the connectors and repositories that still apply while a guest is present.

**Channel only** takes effect where the **New** [Claude Tag version](/docs/claude-tag/admins/workspaces#turn-claude-tag-on-or-off-and-set-the-version-for-a-scope) answers. Under **Channel only** on a scope still set to **Legacy (disabled)**, a channel that includes a guest is treated as **Restrict**.

### Limit which channels Claude can search

By default, workspace search covers public channels across the workspace, including ones Claude hasn't been added to. The **Channels Claude can search** setting narrows workspace search to channels Claude is in. You set it per scope in the **Channels** group on the **Advanced** tab of the **Slack** page or of a workspace's or channel's page under [**Claude's access > Channels**](https://claude.ai/admin-settings/claude-tag?access=channels). Changing it needs an Owner of your Claude organization.

The setting has two values:

| Value | Where workspace search finds messages |
| - | - |
| **All public channels** (default) | Public channels in the workspace, including ones Claude hasn't been added to |
| **Only channels Claude is in** | Public channels Claude has been added to |

Most organizations can leave this on **All public channels**. Under **Only channels Claude is in**, Claude can't find messages in your other public channels, so its answers can miss context your team expects it to have.

On a workspace's or channel's page the setting also offers **Inherit**, which takes the value from the workspace or from the **Slack** page. The most specific scope that sets a value decides, in this order:

1. The channel's own value
2. The workspace's value
3. The value on the **Slack** page, which is **All public channels** until you change it

A value on a channel or workspace replaces the value it would inherit, in either direction. In a channel set to **All public channels**, workspace search covers public channels across the workspace even when the channel's workspace is set to **Only channels Claude is in**.

Neither value adds private channels to workspace search. In a [channel that includes a guest](#restrict-guest-channels), workspace search is unavailable whichever value applies.

### Slack Connect channels

A Slack Connect channel is a channel your Slack workspace shares with another company. The [**How should Claude work in channels with guests**](#restrict-guest-channels) setting, the same one that governs channels that include guests, decides whether Claude answers in one:

* **Restrict** (default): Claude doesn't answer, and posts no notice when someone mentions it.
* **Channel only** or **Full access**: Claude answers. Access in a Slack Connect channel is capped at channel-only access, so **Full access** gives Claude the same [limited access](#what-access-claude-has-in-a-slack-connect-channel) there as **Channel only**.

#### Turn Claude on in Slack Connect channels

To turn Claude on in Slack Connect channels, go to [**Claude's access > Channels**](https://claude.ai/admin-settings/claude-tag?access=channels), open the **Slack** page, a workspace's page, or one channel's page, and on its **Advanced** tab set **How should Claude work in channels with guests** to **Channel only**. An Owner or a [Claude Tag admin](#delegate-claude-tag-administration) can make this change.

The same value applies to the scope's channels that include guests, so a scope already set to **Channel only** or **Full access** for guests answers in its Slack Connect channels too.

When someone who isn't a full member of your workspace adds Claude to a Slack Connect channel with no value of its own, Claude sets that channel's page to **Restrict**. That includes someone from the other company, a guest, a bot or workflow, and an [auto-join pattern](#block-or-auto-join-channels-by-name). To let Claude answer there, open the channel's page under [**Claude's access > Channels**](https://claude.ai/admin-settings/claude-tag?access=channels) and on its **Advanced** tab set **How should Claude work in channels with guests** to **Channel only**.

#### What access Claude has in a Slack Connect channel

Claude answers in a Slack Connect channel where [**How should Claude work in channels with guests**](#restrict-guest-channels) is **Channel only** or **Full access**. Its access there is capped at channel-only access under either value. Claude follows the channel's own instructions, and [bundles](/docs/claude-tag/admins/attach-to-scope) apply there according to how each one is attached:

* **Attached directly to the channel.** The bundle applies whether it was [attached to the channel](/docs/claude-tag/admins/attach-to-scope#attach-to-a-channel) before or after the channel was shared and whoever attached it, unless it's set to apply only in channels with guests.
* **Inherited, or attached by a channel rule.** A bundle inherited from the workspace or the **Slack** page, or attached by a [channel rule](/docs/claude-tag/admins/attach-to-scope#attach-a-bundle-to-channels-by-name), doesn't apply, except a bundle attached specifically for Slack Connect channels.

When a bundle applies there, Claude can use the bundle's connectors and repositories for anyone it answers in the channel, including the other company's people.

> [!WARNING]
>
> Treat the channel's instructions, its notes, and the connectors and repositories Claude has there as available to the other company. Before you turn Claude on in a Slack Connect channel, or share a channel where it's already on, open the channel's page under [**Claude's access > Channels**](https://claude.ai/admin-settings/claude-tag?access=channels), check its bundles, and [remove the channel from any bundle](/docs/claude-tag/admins/attach-to-scope#choose-where-a-bundle-applies) you don't want used there. Check the channel's [memory files](/docs/claude-tag/admins/audit) as well.

When it answers there, Claude also has:

* No connections inherited from the workspace or the **Slack** page.
* No instructions set on the workspace or on the **Slack** page.
* No repositories inherited from the workspace or the **Slack** page.
* No memory other than this channel's own notes. Claude can read and change the [channel's notes](/docs/claude-tag/users/memory#channel-and-workspace-memory) at the request of anyone it answers there, including the other company's people. It can't read or save workspace notes there.
* No [environment set on the scope](/docs/claude-tag/admins/customize#configure-the-environment-for-a-scope). The session runs on the standard environment.

In a Slack Connect channel, Claude also doesn't search your workspace, look up people or channels, read other channels, publish [artifacts](/docs/claude-tag/concepts/security-and-data#artifact-visibility), or set up [routines](/docs/claude-tag/users/proactivity). Routines set up in the channel before it was shared don't run there.

#### Who can use Claude in a Slack Connect channel

People from the other company can talk to Claude by mentioning `@Claude` or by replying in a thread Claude is part of, and Claude answers them. Everyone in the channel, including the other company's people, can read what Claude posts.

* **Limit who can use Claude on Enterprise.** Go to [**Claude's access > Channels > Slack**](https://claude.ai/admin-settings/claude-tag/channels/slack), open the **Advanced** tab, and turn on the **Restrict to roles with Claude Tag access** toggle. Someone from the other company who then mentions `@Claude` to start a conversation gets a message only they can see, and in an existing thread Claude declines their request. The toggle applies to channels and DMs alike, so members of your workspace without a role that grants **Claude Tag in Slack** lose access too.
* **Turn Claude off in Slack Connect channels on Team.** The **Restrict to your organization** toggle doesn't always require sign-in in these channels, for the other company's people or your own. To stop Claude from answering there, go to [**Claude's access > Channels**](https://claude.ai/admin-settings/claude-tag?access=channels) and open the **Slack** page. On its **Advanced** tab, set **How should Claude work in channels with guests** to **Restrict**. Do the same on each workspace's or channel's page that has its own value. Claude then also stops replying in channels with guests that those pages cover.
* **Automatic replies.** While the channel's [**Respond automatically**](/docs/claude-tag/users/when-claude-responds#turn-automatic-replies-on-or-off) setting is on, messages from your members that don't mention Claude reach it, and Claude may reply to some of them on its own. Outside the threads Claude is part of, messages from the other company's people that don't mention Claude reach it only as context, not as requests.
* **Commands.** Your organization's members can send `@Claude` followed by `!help`, `!mute`, `!unmute`, `!restart`, or `!fast`. People from the other company can use only `!help`, and other [commands](/docs/claude-tag/users/commands) do nothing there.

#### When Claude does not answer in a Slack Connect channel

After you [turn Claude on in Slack Connect channels](#turn-claude-on-in-slack-connect-channels), Claude still doesn't answer there in these cases, and posts a notice only in a thread from before the channel was shared:

* **Claude Tag turned off.** The [**Enable Claude Tag** switch](/docs/claude-tag/admins/workspaces#turn-claude-tag-on-or-off-and-set-the-version-for-a-scope) that covers the channel is off.
* **Blocked name.** The channel's name matches one of the [**Blocked channel patterns**](#block-or-auto-join-channels-by-name), except in [some Enterprise Grid setups](#blocked-patterns-on-an-enterprise-grid).
* **Legacy version.** The scope's [Claude Tag version](/docs/claude-tag/admins/workspaces#turn-claude-tag-on-or-off-and-set-the-version-for-a-scope) is **Legacy (disabled)**.
* **Enterprise Grid organization-level installs.** Claude is installed for your whole Enterprise Grid organization rather than per workspace, and none of your own workspaces hosts the channel.
* **Threads from before the channel was shared.** Claude doesn't continue a thread it was already working in before the channel was shared. A mention there gets the notice "This channel is now shared with another organization through Slack Connect, so this thread's earlier session can't continue here," and a new thread works.
* **Messages from the other company's Claude.** Claude doesn't reply to the other company's Claude. If the other company also uses Claude, each company's settings decide only whether its own Claude answers.
* **Messages from other apps, bots, and workflows.** Claude doesn't reply to a message another app, bot, or Slack workflow posts in a Slack Connect channel, even one that mentions `@Claude`. Claude still reads the message as context, so a person who replies to it with `@Claude` gets an answer.

### Channels shared across workspaces in your Enterprise Grid

What happens in a channel shared across more than one workspace inside your Enterprise Grid depends on whether every workspace in it is connected to the same Claude organization.

When the workspaces all belong to your one Claude organization and **Respond in all channels** is on, Claude replies in the channel, but only with the access and settings on your organization's [**Slack**](/docs/claude-tag/admins/attach-to-scope) page. Bundles, instructions, and memory set on a workspace or on that channel don't reach it. Claude posts a notice in the thread explaining these limits, but not on every reply. Where guest access is at its default **Restrict**, the [guest check](#restrict-guest-channels) still runs first and can refuse the reply. With **Respond in all channels** off, a mention can get a notice saying Claude is off instead of a reply, even where a workspace's or channel's own enable switch is on.

When the workspaces belong to different Claude organizations, each with its own settings and plan, Claude won't reply and posts a refusal message instead.

There is no per-channel override for either case.

#### Channels shared with an unpaired workspace

A channel in your Enterprise Grid can be shared between a workspace paired to your Claude organization and a workspace that isn't paired to any Claude organization. Claude can reply in that channel when the app is [installed for the entire Slack organization](/docs/claude-tag/admins/workspaces#install-the-app-across-the-grid) and the enable switch at the top of the **General** tab on your organization's [**Slack**](/docs/claude-tag/admins/attach-to-scope) page is on. Claude uses the access and settings on the **Slack** page, and the work bills to your organization.

Where guest access is at its default **Restrict**, the [guest check](/docs/claude-tag/admins/troubleshooting#this-channel-is-shared-across-multiple-workspaces) runs first and can refuse the reply, for example when the app hasn't been added to the unpaired workspace.

Before Claude acts on a request in the channel, it checks which workspaces the sender belongs to. A person's home workspace is the one Slack lists as the workspace on their account.

* **No other Claude organization is paired in the Grid.** Claude acts on requests from members of your paired workspaces. It also acts on requests from people who belong to unpaired workspaces alone, when the app has been added to their workspace and Slack reports a home workspace for them.
* **Another Claude organization is paired to a workspace in the Grid.** Claude doesn't act on requests from people outside your paired workspaces, or from people whose home workspace is paired to the other organization. Members of your paired workspaces can also get a refusal, so have them use a channel that belongs to a single workspace.

A sender Claude doesn't act for can get [a notice only they can see](/docs/claude-tag/admins/troubleshooting#claude-can%E2%80%99t-work-with-you-in-this-conversation). To narrow who can use Claude there, see [Limit Claude in a channel shared across workspaces](#limit-claude-in-a-channel-shared-across-workspaces).

#### Limit Claude in a channel shared across workspaces

In a channel shared across workspaces in your Enterprise Grid, don't rely on a workspace's or channel's enable switch, or on a [blocked channel pattern](#block-or-auto-join-channels-by-name), to stop Claude for everyone in the channel. Use these controls:

* **Limit Claude to people in your Claude organization.** [Restrict who can use Claude](#restrict-who-can-use-claude). The restriction checks each sender's Claude account or role, whichever workspace they post from, so members of your paired workspaces without one lose access too.
* **Take Claude out of one channel.** Run `/remove @Claude` in that channel. A member can [add Claude back](/docs/claude-tag/admins/for-slack-admins#where-claude-reads-and-posts).
* **Stop new conversations in these channels.** Go to [**Claude's access > Channels > Slack**](https://claude.ai/admin-settings/claude-tag/channels/slack) and turn off the enable switch at the top of the **General** tab. Claude doesn't answer a new mention from any workspace, even where a workspace's or channel's own switch is on. Threads Claude already joined and routines can keep running. Turning this switch off also stops Claude in your other channels, except in workspaces and channels whose own switch is on.

### Migrate from the earlier Claude in Slack

If your organization used the earlier Claude in Slack app, Claude doesn't answer `@Claude` mentions in a channel where the Legacy version is still in effect. A mention there gets the first of these that applies:

* **In a [Slack Connect channel](#when-claude-does-not-answer-in-a-slack-connect-channel):** no reply.
* **In a [channel shared across workspaces in your Enterprise Grid](#channels-shared-across-workspaces-in-your-enterprise-grid):** a notice that Claude can't respond there.
* **In a channel that includes a guest:** the [guest notice](#restrict-guest-channels), unless the channel's guest setting is **Full access**.
* **In any other channel:** the [retirement notice](/docs/claude-tag/admins/troubleshooting#the-legacy-claude-in-slack-bot-is-retired-effective-october-5-2026).

To move a channel off Legacy, open its page under [**Claude's access > Channels**](https://claude.ai/admin-settings/claude-tag?access=channels) and set **Claude Tag version** to **New** on its **Advanced** tab. The [guest setting](#restrict-guest-channels) then decides whether Claude answers in guest and Slack Connect channels. Bundles only apply where the New version answers. See [Turn Claude Tag on or off and set the version for a scope](/docs/claude-tag/admins/workspaces#turn-claude-tag-on-or-off-and-set-the-version-for-a-scope) for the values and [Migrate from the earlier Claude in Slack](/docs/claude-tag/admins/migrate-from-earlier) for the switch.

### Allow or disable direct messages

The **Allow direct messages** toggle controls whether members can message Claude in a one-to-one DM or in a [group DM](#group-dms). When it's off, Claude is reachable only in channels, and no [DM from a member without a Claude account](#direct-messages-from-members-without-a-claude-account) bills to your organization. The default is on, and you must be an Owner of your Claude organization to change it.

To change it, go to [`claude.ai/admin-settings/claude-tag`](https://claude.ai/admin-settings/claude-tag), select **Edit** on the **Direct messages** row, and turn **Allow direct messages** on or off in the dialog. The change saves as soon as you flip the toggle. **Edit** is unavailable while **Enable Claude Tag in Slack**, the switch on the same page, is off. Turning off **Respond in all channels** (or **Respond in channels**) on the **Slack** page doesn't affect direct messages from members who have connected a Claude account. For members who haven't, see [Stop direct messages from members without a Claude account](#stop-direct-messages-from-members-without-a-claude-account).

### Group DMs

A group DM is a Slack direct message among several people. When members add Claude to one, Claude acts with its own [service accounts](/docs/claude-tag/concepts/agent-identity), and the work bills to your organization's [usage balance](/docs/claude-tag/admins/set-spend-limit). [Use Claude Tag in a group DM](/docs/claude-tag/users/group-dms) covers what members can do there.

A group DM has no [scope](/docs/claude-tag/concepts/glossary#scope) of its own, so you can't attach a [bundle](/docs/claude-tag/admins/attach-to-scope) to one group DM or turn Claude off in one. You control every group DM in a workspace together:

* **Access.** Claude works with the bundles, instructions, and repositories on the workspace's page and on the **Slack** page.
* **Stop Claude from answering in group DMs.** Use either control. No setting covers group DMs alone.
  * Turn off the [**Enable Claude Tag** switch](/docs/claude-tag/admins/workspaces#turn-claude-tag-on-or-off-and-set-the-version-for-a-scope) that covers the workspace. Claude also stops answering in the channels that follow that switch.
  * Turn off the [**Allow direct messages**](#allow-or-disable-direct-messages) toggle. Claude also stops answering one-to-one DMs.
* **Who can ask.** If you [restrict who can use Claude](#restrict-who-can-use-claude), the restriction applies in group DMs too. With no restriction, a member who hasn't connected a Claude account can ask in a group DM, and the [limits on one-to-one DMs from those members](#limits-on-direct-messages-from-members-without-a-claude-account) don't apply.
* **Spend.** The organization-wide [spend limit](#set-spend-limits) caps group DM work along with channel work, and the **Default spend limit** applies to each group DM.
* **Version.** Where the workspace's [Claude Tag version](/docs/claude-tag/admins/workspaces#turn-claude-tag-on-or-off-and-set-the-version-for-a-scope) is still **Legacy (disabled)**, set on its own page or inherited from the **Slack** page, Claude doesn't respond in group DMs. To have Claude answer there, open the workspace's page under [**Claude's access > Channels**](https://claude.ai/admin-settings/claude-tag?access=channels) and set **Claude Tag version** to **New** on its **Advanced** tab.

Who is in a group DM, and how Slack shares it, can change whether Claude answers:

* **A Slack guest is in the group DM.** In a workspace outside Enterprise Grid, Claude follows the [**How should Claude work in channels with guests**](#restrict-guest-channels) value on the workspace's page or on the **Slack** page. Under the default, **Restrict**, Claude posts its guest notice instead of an answer. Under **Channel only**, Claude runs with [channel-only access](#how-channel-only-works). Under **Full access**, Claude answers.
* **Someone from another company is in the group DM, through Slack Connect.** Claude doesn't answer, and no setting changes that.
* **On Enterprise Grid, the people in the group DM share no workspace.** Claude doesn't answer.

### Direct messages from members without a Claude account

A Slack workspace member who hasn't connected a Claude account can use Claude in a one-to-one DM for a limited time, billed to your organization's usage balance. When that member uses Claude in a channel, the work bills to your organization the same way, and the same [restriction toggle](#restrict-who-can-use-claude) governs both. Where the conditions in this section aren't met, Claude doesn't act on that member's DM and nothing bills to your organization. The limited time runs once for each member and starts with their first DM that Claude answers on your organization's bill.

A member's DMs bill to your organization when every one of these is true:

* **The workspace is connected to your organization.** The DMs bill the Claude organization the Slack workspace is paired to.
* **Anyone in the workspace can use Claude.** The [restriction toggle](#restrict-who-can-use-claude) is off, which is its default.
* **Direct messages are allowed.** The [**Allow direct messages**](#allow-or-disable-direct-messages) toggle is on, which is its default.
* **Claude is on for the workspace.** The workspace's [**Enable Claude Tag in this workspace** switch](/docs/claude-tag/admins/workspaces#turn-claude-tag-on-or-off-and-set-the-version-for-a-scope) is on, or **Respond in all channels** on the **Slack** page is on when the workspace follows it. If the **Slack** page has the single [**Respond in channels** switch](/docs/claude-tag/admins/workspaces#turn-claude-tag-on-or-off-on-the-team-plan) instead, that switch is on.
* **The member is a full member of the Slack workspace.** A Slack guest's DMs don't bill to your organization.

#### Limits on direct messages from members without a Claude account

Claude stops answering a member's DMs on your organization's bill when the member reaches any one of three limits.

| Limit | Amount for each member |
| :- | :- |
| Time | 7 days from the member's first DM billed to your organization |
| Spend | \$50 of usage, or your **Default spend limit** when that amount is lower |
| Sessions | 50 sessions |

The **Default spend limit** is the one at [`claude.ai/admin-settings/usage/claude-tag`](https://claude.ai/admin-settings/usage/claude-tag) that applies to each channel without a limit of its own. When it's below \$50, each member's DMs stop at that amount. When it's 0, none of these DMs bill to your organization. This usage also counts toward your organization's [spend limit](/docs/claude-tag/admins/set-spend-limit#set-the-spend-limit). The usage page's per-channel breakdown lists channels only, so this usage doesn't appear in it.

Claude checks the limits when each message arrives, so work already running when a limit is reached can finish past it. After a member reaches a limit, their next DM gets a prompt to connect a Claude account, and after connecting, their DMs run on their own Claude account and bill to their own seat.

#### Access in a direct message from a member without a Claude account

A DM session for a member without a Claude account runs as Claude's own identity, the way a [channel session](/docs/claude-tag/concepts/agent-identity#channel-sessions) does. Two facts decide what it can reach:

* **Bundles.** The session reaches the same [bundles](/docs/claude-tag/admins/attach-to-scope) as a channel the member creates in that workspace.
* **Personal connectors.** The member has no Claude account, so the session has no [personal connectors](/docs/claude-tag/concepts/personal-connectors).

#### Daily brief offer for members without a Claude account

The first time a member opens Claude's DM, Claude's greeting can offer a short brief each morning and a wrap at the end of each day, with **Start** and **No thanks** buttons.

* **Start** sets up the two scheduled messages, which read Slack only and bill to your organization inside the same limits. If the member's 7 days haven't started, they start.
* **No thanks** sets up nothing and starts nothing. A message the member sends Claude later starts the 7 days.
* After the member reaches a limit, they get "Your daily briefs are paused. Connect your Claude account to keep them going."

#### Stop direct messages from members without a Claude account

Three controls stop Claude from answering these DMs on your organization's bill. Each one applies to members who have already started and changes something beyond these DMs.

| Control | Where | What else changes |
| :- | :- | :- |
| Turn on the restriction toggle | [**Claude's access > Channels > Slack**](https://claude.ai/admin-settings/claude-tag/channels/slack), under **Access** on the **Advanced** tab | Members without a Claude account in your organization can't use Claude in channels either. See [Restrict who can use Claude](#restrict-who-can-use-claude) |
| Turn off the **Allow direct messages** toggle | [`claude.ai/admin-settings/claude-tag`](https://claude.ai/admin-settings/claude-tag), in the dialog that **Edit** on the **Direct messages** row opens | Members who have connected a Claude account can't DM Claude either |
| Turn off the workspace's **Enable Claude Tag in this workspace** switch, or, for a workspace that follows the **Slack** page, its **Respond in all channels** (or **Respond in channels**) switch | The top of the page's **General** tab. Open the workspace's page or the **Slack** page from the **Channels** tab under [**Claude's access**](https://claude.ai/admin-settings/claude-tag?access=channels) | Claude stops responding in every channel that follows that switch. One-to-one DMs from members who have connected a Claude account keep working |

To confirm the change, have a member who hasn't connected a Claude account send Claude a DM. With **Allow direct messages** off, Claude answers "Your Claude admin has disabled sending direct messages to Claude." With either of the other two controls, Claude answers with a prompt to connect a Claude account. In both cases nothing bills to your organization.

After you turn a control back on, a member who hasn't reached a limit can use Claude in DMs again, and their daily briefs resume. The 7 days keep counting while the control is off.

### Set spend limits

Spend limits live at [`claude.ai/admin-settings/usage/claude-tag`](https://claude.ai/admin-settings/usage/claude-tag), a different page than the main Claude Tag settings; see [when the usage page is available](/docs/claude-tag/admins/set-spend-limit#set-the-spend-limit). Spend trends and per-channel reports live on a separate analytics page; see [Usage analytics](#usage-analytics) below.

A spend limit is a cap on how much of your organization's usage balance Claude Tag can draw each billing period. Setting a limit doesn't fund the balance; on a Team plan, [fund the usage balance first](/docs/claude-tag/admins/set-spend-limit) or Claude won't respond in channels regardless of the limit.

* **Organization-wide limit.** Caps total Claude Tag spend across every channel.
* **Default spend limit.** A default limit applied to each channel that doesn't have its own.
* **Per-channel limits.** Set on any channel from its row in the per-channel spend table, in addition to the organization limit. A channel doesn't need its own scope to take a limit.
* **Per-channel spend.** How much each channel has spent against its limit in the current billing period, on the same page. Usage covered by a promotional credit isn't counted here and shows as \$0.00. The **Spend by channel** table at [`claude.ai/analytics/claude-tag`](https://claude.ai/analytics/claude-tag) shows list-price spend including covered usage.

Work that would exceed a limit is declined rather than silently truncated. A user blocked by a limit can request more usage from their admin in Slack, and the admin notification names whether the usage balance or the limit caused the block.

### Usage analytics

Spend trends live at [`claude.ai/analytics/claude-tag`](https://claude.ai/analytics/claude-tag), the Claude Tag section of the Analytics dashboard, refreshed once a day. It shows total and projected month-end spend for the period you pick, spend by channel with a CSV export, DM versus channel spend, [spend by kind of work](/docs/claude-tag/admins/set-spend-limit#see-spend-by-kind-of-work), and any promotional credit. Billed figures are shown after your discount. Anyone with permission to view your organization's Analytics dashboard can open it; it has no controls, so use the usage page to change a limit. The two pages link to each other.

When the period you pick falls within the current month, the **Spend by channel** table shows a **Billed** column and a **List price** column. Usage covered by a promotional credit shows as \$0.00 under **Billed** and at its list price under **List price**.

## Delegate Claude Tag administration

On the Enterprise plan, the **Claude Tag Admin** permission lets a member of your Claude organization administer Claude Tag without the Owner role. It's a permission in [custom roles](https://claude.ai/admin-settings/roles), listed under **Product controls** in the role editor; an Owner sets it up. To delegate the setup of one channel instead, add a [channel manager](#delegate-channel-setup-to-channel-managers).

A member whose custom role includes the permission is a Claude Tag admin. A Claude Tag admin can:

* Create and edit [bundles](/docs/claude-tag/admins/add-connections), including their credentials, domain entries, repository grants, and [plugins](/docs/claude-tag/admins/add-connections#attach-plugins), and attach bundles to the organization, a workspace, or a channel
* Edit workspace and channel settings at [`claude.ai/admin-settings/claude-tag`](https://claude.ai/admin-settings/claude-tag), such as custom instructions and the default model
* Turn Claude on or off for a workspace or a channel with its **Enable Claude Tag** switch, or for every channel with the **Respond in all channels** switch on the **Slack** page
* Add and remove [channel managers](#delegate-channel-setup-to-channel-managers), if the role also sets **Identity & Access** to **Can manage**
* Open [on-call setup](/docs/claude-tag/admins/setup-oncall) at [`claude.ai/oncall`](https://claude.ai/oncall)
* Set a scope's [**How should Claude work in channels with guests**](#restrict-guest-channels) setting to **Restrict** or **Channel only**; choosing **Full access** or setting a scope back to **Inherit** stays with Owners

Some actions stay outside the permission:

* **Owner-only**: the **Enable Claude Tag in Slack** switch; the [**Allow direct messages**](#allow-or-disable-direct-messages) toggle; the [restriction toggle](#restrict-who-can-use-claude); pairing or disconnecting workspaces; [channel name patterns](#block-or-auto-join-channels-by-name) and the bundles on them; and the [**Channels Claude can search**](#limit-which-channels-claude-can-search) setting
* **Session retention**: changing the [**Retention period for Claude Tag sessions**](/docs/claude-tag/concepts/data-lifecycle#delete-inactive-sessions-automatically) setting needs the Owner role or a custom role that sets **Privacy** to **Can manage**
* **The Claude GitHub App**: [installing the app](/docs/claude-tag/admins/configure-github) needs an owner of your GitHub organization
* **Spend limits and usage analytics**: [usage analytics](#usage-analytics) is open to anyone with permission to view your organization's Analytics dashboard; [spend limits](/docs/claude-tag/admins/set-spend-limit) live on the usage page

### Give a member the Claude Tag Admin permission

**1. Create a role**

Go to [**Organization settings > Roles**](https://claude.ai/admin-settings/roles), select **Add role**, and give the role a name.

**2. Grant the permission**

On the role's **Admin permissions** tab, set **Claude Tag Admin**, under **Product controls**, to **Can manage**. Changing the member's role type to **Custom** takes them off the built-in Admin role, so if the member is an Admin today, also set **User Management** to **Can manage** and **Analytics** to **Can view**, both under **Admin controls**. Leave the **Capabilities** and **Connectors** tabs as they are, then select **Save**.

**3. Assign the role through a group**

A custom role applies to the members of the groups it's assigned to. Go to [**Organization settings > Groups**](https://claude.ai/admin-settings/groups) and select **Add group**. Name the group and pick the new role under **Roles**. Add the member under **Members**, then select **Add group**. To use a group the member is already in, open the role on the [**Roles** page](https://claude.ai/admin-settings/roles) instead and add that group on its **Details** tab.

**4. Change the member's role to Custom**

On the [**Members** page](https://claude.ai/admin-settings/members), change the member's role to **Custom**. Custom roles apply only to members whose role type is **Custom**. If member roles are managed through your identity provider, make the change in the identity provider instead.

**5. Confirm the member's access**

The member can now open **Claude Tag** under **Products** in **Organization settings**. If it isn't listed for them yet, have them refresh the page.

## Delegate channel setup to channel managers

A channel manager is a member of your Claude organization who can set up Claude in specific channels without the Owner role. Channel managers are available on the Enterprise plan. An Owner can add or remove them, and so can a [Claude Tag admin](#delegate-claude-tag-administration) whose role also sets **Identity & Access** to **Can manage**.

You name channel managers one channel at a time. For that channel, a channel manager sets the default model, adds repositories, manages credentials and plugins in the channel's bundle, and edits channel instructions. Every other setting at [`claude.ai/admin-settings/claude-tag`](https://claude.ai/admin-settings/claude-tag) stays with Owners; on the Enterprise plan, an Owner can delegate most of them through the [**Claude Tag Admin** permission](#delegate-claude-tag-administration).

### What a channel manager can do on the Configure page

A channel manager has to be a member of the channel in Slack. The channel's [Configure page](/docs/claude-tag/users/good-habits#configure-claude-for-a-channel), which opens on claude.ai from the **Configure** link in any Claude reply, is split into tabs. In a channel you assigned to them, a channel manager sees the **Default model** card on the **General** tab and the repository and access bundle cards on the **Tools and access** tab. Members without the role don't see those cards. Owners and [Claude Tag admins](#delegate-claude-tag-administration) also see an **Admin** tab, whose **Channel settings** card holds some of the channel scope's settings from admin settings.

| Setting | What a channel manager can do |
| :- | :- |
| **Default model** | Choose the model new threads in the channel start on, from the models your organization allows. **Inherit** keeps the workspace or organization default |
| **Repositories** | Add repositories beyond the ones your bundles already grant the channel. They can add only repositories their own GitHub account is an admin of |
| **Access bundles** | Add, rotate, test, and remove credentials, and turn [plugins](/docs/claude-tag/admins/add-connections#attach-plugins) on or off, in the bundle Claude created for the channel and in any bundle they created for it. If the channel has no bundle yet, they can create one. They can't edit a bundle that an Owner or a [Claude Tag admin](#delegate-claude-tag-administration) created, or a bundle that other channels share |

When a channel manager adds a credential, Claude also allows the host that credential uses. Channel managers can't change the bundle's domains or rules in any other way. A channel manager can't add, change, or rotate credentials that use Claude's own identity (mutual TLS, AWS or GCP service identity, and IAP), but can delete one from the channel's bundle, including one an Owner added. If that happens, Claude loses access to that service until an Owner or a [Claude Tag admin](#delegate-claude-tag-administration) adds the credential back.

If you detach the channel's own bundle from the channel, its channel managers can't save settings for the channel; they see an error saying the channel's configuration was suspended by an administrator. They don't get a new bundle. Attach the bundle again to restore their access.

A channel manager can edit channel instructions even when the scope's [Channel member edits](/docs/claude-tag/admins/attach-to-scope#restrict-who-can-set-channel-instructions) setting is **Block**.

Channel managers see their assigned channels at [`claude.ai/admin-settings/claude-tag`](https://claude.ai/admin-settings/claude-tag); organization and workspace settings are read-only for them. Tell them when you add them.

### Add a channel manager

Channel managers are built on [custom roles](https://claude.ai/admin-settings/roles). When you add the first manager to a channel, you create a custom role for it, named **Channel managers** plus the channel's name and ID, with the **Claude Tag channel setup** permission. A custom role works only for members on the **Custom roles** access level, so the last step below checks each manager's level.

**1. Open the channel's page**

Go to [**Claude's access > Channels**](https://claude.ai/admin-settings/claude-tag?access=channels) and open the channel's page. The channel must be a public or private channel. If it isn't listed, [add Claude to the channel](/docs/claude-tag/users/getting-started#add-claude-to-a-channel) in Slack first.

**2. Add people or a group**

In the page's header, select **Add managers**. Search for people and groups, and select each one to add. People you add join the channel's default group. A group you pick comes from [`claude.ai/admin-settings/groups`](https://claude.ai/admin-settings/groups), and the same group can manage several channels.

**3. Check each manager's access level**

When you add a member on the User or Claude Code user level, you move them to the **Custom roles** level in the same step; if they already hold other custom roles, you confirm the move first. For a member on any other level, you see **Not in effect** until you change their level on the Members page. Adding a group changes nobody's level.

If you're a Claude Tag admin, the move also needs **User Management** set to **Can manage** on your role. Without it, the member is still added but shows **Not in effect** until their access level is changed on the Members page.

If your identity provider manages access levels, you can't change a level on the Members page, and the move doesn't happen. Put the channel managers in an identity provider group and map that group to the **Custom roles** level instead. If you turn on identity provider management after adding channel managers, the next sync sets every member's level from your group mappings, so managers you moved by hand show **Not in effect** until a mapped group covers them. The role and its group are kept; you don't need to add the managers again.

Owners can already configure every channel, so you see them as **Already has full access** and can't add them.

Leave the role as it was created: assigned to its channel, with **Claude Tag channel setup** as its only permission. If the role's permissions are changed on the Roles page, the channel's **Add managers** list stops recognizing the role and refuses to add or remove any, with a notice that points you to the Roles page. To recover, set the role's permissions back to exactly **Claude Tag channel setup**; the group and its members are kept. To give channel managers any other permission, create a separate role for it.

### Remove a channel manager

To remove a channel manager, select **Add managers** on the channel's page. The current managers are listed first, each with a check mark. Select a member you added directly, or a group you added, to remove it. The member keeps their access level and any other custom roles. The manager cards on the channel's Configure page disappear for them.

### Verify a channel manager's access

In the list behind **Add managers** on the channel's page, people added directly show **Not in effect** when their access level doesn't support the role; the role works only on the **Custom roles** access level, so change the member's level on the Members page to put it into effect. An active manager sees the **Default model**, repository, and access bundle cards on the channel's [Configure page](/docs/claude-tag/users/good-habits#configure-claude-for-a-channel), so asking them to open that page confirms the setup.

### Audit channel manager activity

Channel manager activity is recorded in your organization's audit log, which you read through the [Compliance API](https://platform.claude.com/docs/en/api/compliance). The log records:

* **Role channel assignments.** When a channel is assigned to a channel manager role or removed from it, with the role and the number of channels before and after.
* **Credential changes.** Each credential a channel manager creates, updates, rotates, or deletes, with the Slack workspace and channel it was for and the roles that granted the permission, so you can tell a channel manager's change from an Owner's. Secrets are never included.
* **Configure page changes.** Which settings a channel manager saved from the Configure page, such as the default model, repositories, or channel instructions. The log records which fields changed, not the values entered.

The [**Activity** page](/docs/claude-tag/admins/audit) at [`claude.ai/admin-settings/claude-tag/audit`](https://claude.ai/admin-settings/claude-tag/audit) doesn't list these events; it covers scheduled work, memory, and network events.

## Permissions by role

Creating bundles and binding them to scopes need an Owner or a [Claude Tag admin](#delegate-claude-tag-administration). Pairing workspaces needs an Owner. Editing [channel name patterns](#block-or-auto-join-channels-by-name) and changing [which channels Claude can search](#limit-which-channels-claude-can-search) need an Owner too.

A [channel manager](#delegate-channel-setup-to-channel-managers) configures only the channels assigned to them. Everything else happens inside the channel and is open to its members. The built-in **Admin** role doesn't include the **Claude Tag Admin** permission. A member with that role can take the actions in the Channel member column, in channels they belong to.

The table lists each action and who can take it, with no column for Claude Tag admins; the actions that permission covers are listed under [Delegate Claude Tag administration](#delegate-claude-tag-administration).

| Action | Owner | Channel manager | Channel member |
| :- | :- | :- | :- |
| Pair a workspace | Yes | No | No |
| Create, edit, or delete a bundle, or choose where it applies | Yes | Only to create a bundle for an assigned channel | No |
| Edit a bundle's repositories, domains, or instructions | Yes | No | No |
| Edit a bundle's credentials or plugins | Yes | Yes, in a bundle created for an assigned channel | No |
| Add or delete a [channel rule](/docs/claude-tag/admins/attach-to-scope#attach-a-bundle-to-channels-by-name), or change the bundles or environment on one | Yes | No | No |
| Set guest channels to **Full access** or back to **Inherit** | Yes | No | No |
| Change other settings on a scope's page, such as instructions, model, and the **Enable Claude Tag** switch | Yes | No | No |
| Add a channel manager | Yes | No | No |
| Set a channel's default model or repositories from the Configure page | Yes | Yes, in assigned channels | No |
| Set a channel's default model by asking Claude in a thread, unless the scope's [Channel member edits](/docs/claude-tag/admins/attach-to-scope#restrict-who-can-set-channel-instructions) setting is **Block** | Yes | Yes | Yes |
| Change a channel's [**How Claude participates**](/docs/claude-tag/users/when-claude-responds#turn-automatic-replies-on-or-off) setting | Yes | Yes, in assigned channels | Yes, unless the scope's [**Channel member edits**](/docs/claude-tag/admins/attach-to-scope#restrict-who-can-set-channel-instructions) setting is **Block** |
| Write channel memory | Yes, in the channel | Yes, in the channel | Yes |
| Set channel instructions from the Configure link | Yes | Yes, in assigned channels | Yes, unless the scope's [Channel member edits](/docs/claude-tag/admins/attach-to-scope#restrict-who-can-set-channel-instructions) setting blocks it |
| Create, list, or disable a scheduled job in the channel | Yes, in the channel | Yes, in the channel | Yes |
| Remove Claude from a channel | Yes | Yes, with `/remove`, unless your Slack admin restricts it | Yes, with `/remove`, unless your Slack admin restricts it |

Scheduled jobs run with the channel's credentials, so a member creating one can't reach anything the channel itself can't.

## Controls that aren't available

These are controls an admin might look for that Claude Tag doesn't have.

* **Third-party deployment.** Claude Tag runs on Anthropic's first-party service; it isn't available through third-party deployments.
* **Renaming or rebranding the app.** The Claude app's name, @-handle, and avatar in Slack are fixed; there is no per-workspace rename setting.
* **Per-user spend caps on channel work.** Spend limits apply at the organization and channel level. There's no way to cap what one member can spend in channels; one-to-one DM usage from a member who has connected a Claude account bills to that member's own seat and follows the seat's usual limits.
* **A switch for group DMs alone, or settings for one group DM.** You can't attach a bundle to one group DM, turn Claude off in one, or stop Claude from answering in group DMs without also stopping it in one-to-one DMs or the workspace's channels. See [Group DMs](#group-dms).
* **Per-channel responder allowlist.** The restriction toggle governs who can invoke Claude across the workspace; you can't narrow it to a list of people for one channel only.
* **An open-internet switch in Claude Tag settings.** A channel sandbox reaches only allowed hosts. To let Claude reach a public API, an Owner or a [Claude Tag admin](#delegate-claude-tag-administration) [adds that hostname to a bundle as a domain](/docs/claude-tag/admins/add-connections#allow-a-host-without-a-credential). For broad web access, an Owner pins an [environment](/docs/claude-tag/concepts/glossary#environment) whose network access level is **Full access** on the scope. [Allow-all egress](/docs/claude-tag/admins/add-connections#allow-all-hosts), a `*` domain entry, admits requests that go through [Agent Proxy](/docs/claude-tag/concepts/agent-identity#agent-proxy) to any host, on the ports and with the methods it allows. For pages Claude opens with its built-in fetch tool, see [Web search vs. network requests](/docs/claude-tag/concepts/agent-identity#web-search-vs-network-requests).
* **A web search toggle for channels.** No setting turns web search off for channel sessions; the web search capability setting in claude.ai admin settings governs claude.ai chat, not channels. Web search runs on Anthropic's servers rather than from the channel sandbox, so Domains entries and egress settings don't govern it, and a search opens no new path out of the sandbox; search requests travel to Anthropic the same way the session's model traffic already does. See [Web search vs. network requests](/docs/claude-tag/concepts/agent-identity#web-search-vs-network-requests).
* **A switch to turn workspace search off.** Claude can search public channels by keyword the same way any Slack user can; it can't read a channel's full history unless it's been added there. No setting turns workspace search off. The [**Channels Claude can search**](#limit-which-channels-claude-can-search) setting narrows it to channels Claude is in. No setting enables search in [channels that include guests](#restrict-guest-channels), where it's unavailable.
* **Session length enforcement.** Your organization's Slack session-length policy is not enforced on this surface.
* **IP allowlist and tenant restrictions for Slack messages.** Your Claude organization's [IP allowlist](https://platform.claude.com/docs/en/manage-claude/ip-allowlist) and [tenant restrictions](https://support.claude.com/en/articles/13198485-enforce-network-level-access-control-with-tenant-restrictions), available on the Enterprise plan, don't cover the messages people send Claude in Slack. Those messages reach Anthropic from Slack's servers rather than from the sender's network. Both controls still apply to your organization on claude.ai, for example when an Owner changes Claude Tag settings. To limit who can message Claude in Slack, see [Restrict who can use Claude](#restrict-who-can-use-claude).
* **Location-based access for Slack messages.** See [Require sign-in for members in unsupported regions](#require-sign-in-for-members-in-unsupported-regions).

## Related resources

* [Configure per-channel access](/docs/claude-tag/admins/attach-to-scope): change the scopes these controls apply to
* [How agent identity works](/docs/claude-tag/concepts/agent-identity): the model these controls operate on
* [Security and data handling](/docs/claude-tag/concepts/security-and-data): what these controls don't cover (data flow, retention, where credentials are stored)
* [Data lifecycle and deletion](/docs/claude-tag/concepts/data-lifecycle): which of these controls delete data and which only stop Claude responding