# Set a spend limit
Source: https://claude.com/docs/claude-tag/admins/set-spend-limit

Claude Tag channel work bills to your organization's usage balance. Set the spend limit and see what happens when it's reached.

Work Claude does in channels and group DMs bills to your **organization's usage balance**, not to individual seats. The **spend limit** is a cap you set on how much of that balance Claude Tag can use each month.

## How Claude Tag usage is billed

Slack users can work with Claude in channels [without holding a Claude seat](/docs/claude-tag/admins/restrict-access#restrict-who-can-use-claude).

| Work | Bills to | Capped by |
| :- | :- | :- |
| Channel work | Your organization's usage balance | The spend limit, plus any [per-channel limits](/docs/claude-tag/admins/restrict-access#set-spend-limits) |
| [Group DM](/docs/claude-tag/admins/restrict-access#group-dms) work | Your organization's usage balance | The spend limit, plus the [**Default spend limit**](/docs/claude-tag/admins/restrict-access#set-spend-limits), which applies to each group DM |
| Reading a channel or group DM, [deciding whether to reply](/docs/claude-tag/users/when-claude-responds#what-claude-does-with-a-channel-message), and short replies from what Claude already knows | Nothing | Not counted toward any limit. A working session Claude starts from the channel is channel work, above |
| A one-to-one DM from a member who has connected a Claude account | The sender's own seat | The seat's usual limits, not the spend limit |
| A [one-to-one DM from a member who hasn't connected a Claude account](/docs/claude-tag/admins/restrict-access#direct-messages-from-members-without-a-claude-account) | Your organization's usage balance | The [limits for each member](/docs/claude-tag/admins/restrict-access#limits-on-direct-messages-from-members-without-a-claude-account) |

## Whether this step is required depends on your plan

| Your plan | What you need to do here |
| :- | :- |
| **Team** | **Required, before anything runs.** A Team plan has no usage balance until it's funded, and Claude won't respond in channels until it is. Buy credits at [`claude.ai/admin-settings/usage`](https://claude.ai/admin-settings/usage), then set a spend limit. |
| **Enterprise (invoiced)** | **Recommended.** Usage bills to your invoice with no upper bound until you set a spend limit. Set one to cap exposure during the pilot. |

## Set the spend limit

Not every organization sees this page. A trial organization that hasn't enabled usage billing, a single-seat Team plan, or an admin whose role can't view billing is redirected to personal usage settings instead. An organization with a hybrid desktop deployment is redirected to personal settings. If your organization bills through a reseller, the page is not available and these steps don't apply; your organization's usage is funded through the reseller instead.

**1. Open the usage page**

Go to [`claude.ai/admin-settings/usage/claude-tag`](https://claude.ai/admin-settings/usage/claude-tag).

**2. Enter an amount**

Enter an amount in your organization's billing currency. The spend limit resets at the start of each month and applies across every paired workspace. You can change it any time.

There's no published per-task cost guidance. For a pilot, set a spend limit you're comfortable with for the first month, then watch the per-channel usage breakdown on the same page and adjust. If a promotional credit covers the pilot's usage, that breakdown shows \$0.00. In that case, watch the **List price** column of the **Spend by channel** table at [`claude.ai/analytics/claude-tag`](https://claude.ai/analytics/claude-tag) instead.

## Warnings before the limit is reached

When your organization's Claude Tag usage passes 75% of the monthly spend limit, Claude posts a heads-up in Slack, and it posts another at 90%. A channel with its own [per-channel limit](#per-channel-limits) gets the same two heads-ups for that limit.

* **Where it appears**: at the top level of the channel Claude was working in when usage crossed the threshold, so everyone there sees it, not only the thread that triggered it. Usage in a one-to-one DM with Claude doesn't post one.
* **What it says**: it begins `:warning: Heads up`, names the share of the limit used, and says that an Owner of your Claude organization can raise the limit
* **How often**: each threshold posts at most once per month for the organization's limit, and at most once per month for each channel's limit. After the limit is raised, the heads-ups can post again on the way to the new limit.

## What happens when the spend limit is reached

When usage reaches the spend limit, Claude stops and tells the requester in the thread that it couldn't finish. The requester can ask an admin to raise the limit.

Starting January 1, 2027 (UTC), most organizations' spend limits count usage after any negotiated discount. Before that date, they count usage at list price.

If the [usage page](https://claude.ai/admin-settings/usage/claude-tag) says it shows "list-price spend," your limits count list price. Any discount still applies to your invoice.

### Rate limits versus the spend limit

The spend limit caps how much your organization is charged. It doesn't change how fast Claude can work. Claude Tag also applies its own throughput limits on how quickly threads can be started and messages delivered, and an organization with many busy channels can hit one while the spend limit still has plenty of room.

When that happens, Claude tells the requester in the thread that it hit a rate limit and names a short wait, usually a few seconds. Re-send the message after the wait. Raising the spend limit doesn't clear a rate limit, and a rate-limited request doesn't spend anything.

| Claude says | Limit reached | What to do |
| :- | :- | :- |
| The spend limit is reached | Spend limit | Raise it on the usage page above |
| It hit the session rate limit, or is rate limited delivering a message | Throughput limit | Wait the few seconds the reply names, then re-send. If your organization hits this often, contact your account team. |

## Per-channel limits

Per-channel limits and the per-channel spend breakdown are on the same usage page. See [Set spend limits](/docs/claude-tag/admins/restrict-access#set-spend-limits) for the full set of controls.

## Attribute costs by channel

In claude.ai you see spend per channel, not per user. Channel work bills to your organization's usage balance, not to any user's seat.

The usage page at [`claude.ai/admin-settings/usage/claude-tag`](https://claude.ai/admin-settings/usage/claude-tag) shows spend broken down by channel. Usage covered by a promotional credit isn't counted there and shows as \$0.00. To see each channel's list-price spend for the current month including covered usage, use the **List price** column of the **Spend by channel** table at [`claude.ai/analytics/claude-tag`](https://claude.ai/analytics/claude-tag).

To attribute spend to teams or departments for showback or chargeback reporting, structure channels so each maps to one team or department, and give those channels [their own scopes](/docs/claude-tag/admins/attach-to-scope). The per-channel breakdown then reads as your per-team report, and per-channel spend limits act as team-level budgets.

Organizations on a Claude Enterprise plan can also pull channel spend per Slack user from the Analytics API, which attributes Claude's channel work to individual Slack users. See [Attribute costs to users](/docs/claude-tag/admins/attribute-costs).

One-to-one DMs are separate. A DM from a member who has connected a Claude account bills to the sender's own seat, not to the organization's usage balance. A [DM from a member who hasn't connected a Claude account](/docs/claude-tag/admins/restrict-access#direct-messages-from-members-without-a-claude-account) can bill to the organization's usage balance.

## See spend by kind of work

On the analytics page at [`claude.ai/analytics/claude-tag`](https://claude.ai/analytics/claude-tag), you see channel spend split into four categories. The page refreshes once a day, so today's activity appears tomorrow and a new month is empty until its first complete day. The split shows which kind of work is driving spend. For each billed category you see its share of channel spend over the period you pick; Monitoring shows as not billed. The shares are approximate; for exact amounts, use your invoice.

* **Engaged**: threads where someone @-mentioned Claude, replied to Claude, or asked it for a reminder
* **Proactive**: work Claude picked up or started on its own, before anyone addressed it
* **Scheduled**: recurring scheduled work
* **Monitoring**: Claude reading the channels it belongs to, which isn't billed

Reading a channel Claude belongs to, whether or not anyone tags it, doesn't draw from the usage balance. When Claude starts a working session on its own, that session bills to the balance under Proactive. To stop Claude from starting work on its own in a channel, turn off the channel's [Respond automatically](/docs/claude-tag/users/when-claude-responds#turn-automatic-replies-on-or-off) setting. One-to-one DMs from members who have connected a Claude account aren't included, because they bill to the sender's seat.

## Related resources

* [Verify your setup](/docs/claude-tag/admins/setup-overview#verify-your-setup): run a first task in a channel
* [Restrict where Claude Tag operates](/docs/claude-tag/admins/restrict-access#set-spend-limits): per-channel limits and the usage page in full