# Set up Claude Tag for on-call
Source: https://claude.com/docs/claude-tag/admins/setup-oncall

Put Claude on call for incident response in Slack: run setup at claude.ai/oncall, pick or auto-join incident channels, and cap spend.

Claude Tag on-call puts Claude on call with your team for incident response in Slack. Claude watches your monitoring tools and posts what it finds, or joins your incident channels and investigates alongside your team. Your team keeps its own on-call rotation, and Claude works alongside whoever is on call. You set up on-call for your whole organization at [`claude.ai/oncall`](https://claude.ai/oncall).

On-call is available on the Team and Enterprise plans. Who can open [`claude.ai/oncall`](https://claude.ai/oncall) and run setup depends on your plan.

* **Team plan:** any member of your organization. A change that affects the whole organization saves only if your account has permission to make it.
* **Enterprise plan:** an Owner or a [Claude Tag admin](/docs/claude-tag/admins/restrict-access#delegate-claude-tag-administration), meaning a member whose custom role sets **Claude Tag Admin** to **Can manage**. Other members, including those with the built-in **Admin** role and [channel managers](/docs/claude-tag/admins/restrict-access#delegate-channel-setup-to-channel-managers), don't see **On-call** in the **Code** sidebar and can't open setup.

## What an on-call is

Your organization's on-call is an [Access bundle](/docs/claude-tag/concepts/glossary#access-bundle) carrying the connections, repositories, and skills Claude uses for incident work. The bundle attaches to the channels you pick during setup, and any [routines](/docs/claude-tag/concepts/glossary#routine) you schedule in those channels, like a morning incident digest, run alongside it. Setup builds the bundle, and afterward you edit it in [Give Claude access](/docs/claude-tag/admins/add-connections).

Setup offers two ways for Claude to work, and you can use either or both.

* **Watch your alerts.** Claude watches your monitoring tools and posts what it finds in a channel you choose.
* **Join incident channels.** Claude joins the incident channels you pick and investigates alongside your team, without waiting to be tagged. A channel-name prefix, like `incident-`, has Claude join public channels that match.

On-call work is billed to your organization as usage. You can cap it with a monthly spend limit. [Set a spend limit](/docs/claude-tag/admins/set-spend-limit) covers what counts toward the limit and what happens when it's reached.

## Run setup

Go to [`claude.ai/oncall`](https://claude.ai/oncall), or open [**Code**](https://claude.ai/code) in claude.ai and click **On-call** in its sidebar. The page shows one on-call for your whole organization, so anyone else who can open it sees the same settings.

The page opens on setup cards for your organization's shared on-call. The cards cover what Claude needs for incident work, such as connecting monitoring and alerting tools, granting repositories, and picking the Slack channels Claude works in. Adding a Slack channel or a channel-name prefix is the one required step. After that, click the **Done** button at the top of the page to leave setup.

If you'd rather be interviewed than work through the cards yourself, click the **Chat to set up on-call** button. Claude asks how your team runs incidents and sets up the on-call from your answers.

## Channels Claude joins

During setup you pick the Slack channels where Claude does its on-call work. You can name channels directly, set a channel-name prefix, or both.

* **Pick channels.** Choose the channels Claude should work in. To add a private channel, type `/invite @Claude` in that channel in Slack.
* **Set a channel-name prefix.** A prefix, like `incident-`, has Claude join matching channels automatically, so a channel opened mid-incident gets Claude without anyone adding it.

With a prefix set, Claude joins a public channel when it's created with a matching name or renamed to one. When an Owner adds the prefix at [`claude.ai/oncall`](https://claude.ai/oncall), Claude also joins up to 20 matching public channels that already exist. A prefix never adds Claude to a private channel or to a channel shared with another organization.

By default, a matching channel gets the on-call's connections, repositories, and skills once Claude is in it, as long as the channel has no guests and isn't shared with another workspace or organization. To add Claude to a matching channel it didn't join, type `/invite @Claude` in that channel in Slack. Claude doesn't work in channels that your organization has [turned off or blocked by name](/docs/claude-tag/admins/restrict-access#block-or-auto-join-channels-by-name).

A prefix matches channel names literally, so wildcards aren't accepted. It takes lowercase letters, numbers, hyphens, periods, and underscores, runs 3 to 79 characters, and starts with a letter or number.

## Manage the on-call after setup

Claude is on call in the channels you chose and in the channels it joins through a [channel-name prefix](#channels-claude-joins). The on-call's connections, repositories, and skills make up its [Access bundle](/docs/claude-tag/concepts/glossary#access-bundle). To change the on-call later, go to [`claude.ai/oncall`](https://claude.ai/oncall). Outside setup, these roles manage the on-call's Access bundle:

* **Owner:** edit the bundle in [Give Claude access](/docs/claude-tag/admins/add-connections), [set per-channel access](/docs/claude-tag/admins/attach-to-scope), and [change the monthly spend limit](/docs/claude-tag/admins/set-spend-limit)
* **[Claude Tag admin](/docs/claude-tag/admins/restrict-access#delegate-claude-tag-administration), on the Enterprise plan:** edit the bundle and set per-channel access

## Related resources

* [Set up Claude Tag](/docs/claude-tag/admins/setup-overview): the standard setup steps, and how to verify your setup afterward
* [How agent identity works](/docs/claude-tag/concepts/agent-identity): why Claude gets its own accounts in your tools
* [Watch monitors and alerts](/docs/claude-tag/users/use-cases/watch-monitors): what Claude's monitoring work looks like in a channel