# Set up Claude Tag
Source: https://claude.com/docs/claude-tag/admins/setup-overview

Set up Claude Tag for your organization: pair your Slack workspace, add Claude to channels, launch, give Claude access to your tools, and check that it works.

[Claude Tag](https://claude.com/product/tag) is Claude working in your team's Slack channels. Setup connects Claude to your Slack workspace and turns Claude Tag on. Claude gets access to your other tools, like your issue tracker or data warehouse, after setup. Running setup requires the Owner role in a Claude organization on a Team or Enterprise plan.

Go to [`claude.ai/admin-settings/claude-tag`](https://claude.ai/admin-settings/claude-tag) and click **Start setup** (**Resume setup** if you started earlier). The setup page walks you through these steps in order.

1. [Pair your Slack workspace](#pair-your-slack-workspace): install the Slack app and redeem a pairing code
2. [Connect GitHub](#connect-github): appears only when your organization hasn't installed the Claude GitHub App, and you can skip it
3. [Buy usage credits](#buy-usage-credits): appears only when your organization pays by card in US dollars and has no credits
4. [Launch Claude Tag](#launch-claude-tag): add Claude to channels and turn Claude Tag on

If you leave after pairing a workspace, click **Resume setup** to continue from the next step. Your choices on the launch step aren't saved until you click **Launch Claude Tag**.

When you've launched, [give Claude access to your tools](#give-claude-access-to-your-tools) and [verify your setup](#verify-your-setup).

> [accordion] Before you start: check that you have what setup needs
>
> | Prerequisite | Why you need it | If you don't have it |
> | :- | :- | :- |
> | A **Team or Enterprise plan** on claude.ai | Claude Tag is available on Team and Enterprise plans, on Anthropic's first-party service. It isn't available on individual plans (Free, Pro, Max, or Ultra), or for third-party deployments. | Start a Team or Enterprise plan at [claude.com/pricing](https://claude.com/pricing) |
> | A Claude organization **without Zero Data Retention (ZDR), customer-managed encryption (CMEK), or the HIPAA configuration for Claude Code (local mode) and Cowork (local mode)** | Claude Tag stores channel memory and session transcripts, which ZDR doesn't permit. A CMEK policy and the HIPAA configuration don't allow Claude Tag either. | Claude Tag isn't available to organizations with any of these. See [Healthcare organizations](/docs/claude-tag/admins/healthcare#plan-and-organization-requirements) |
> | **Owner** role in the Claude organization you're setting up | Setup pairs a workspace and turns Claude Tag on, and only an Owner can do either. Roles are per organization, so being an Owner elsewhere doesn't carry over. | Ask an Owner to run setup, or have one promote you at [`claude.ai/admin-settings/members`](https://claude.ai/admin-settings/members) |
> | A **Slack workspace admin** | Running `@Claude connect` requires a Slack workspace admin; installing the app usually does too. | If that's someone else, [send them the install request](#if-you-re-not-the-slack-workspace-admin) early (app approval can take time), and plan to be online together when you pair; pairing codes expire 15 minutes after they're issued |
> | **Usage credits** (Team plans) | Channel work draws from your organization's usage balance; on a Team plan nothing runs until credits are loaded. | Buy credits at [`claude.ai/admin-settings/usage`](https://claude.ai/admin-settings/usage) |
> | A **public channel** for Claude to join | The launch step asks you to select at least one public channel, and you can [verify your setup](#verify-your-setup) there. | Create a public Slack channel for the pilot, or pick any existing one |
>
> If any of your services restrict traffic by IP, file the [network requirements](/docs/claude-tag/admins/network-requirements) request with your network team early; in many organizations, IP allowlist changes take days to approve.
>
> If you see **View setup guide** and **Go to chat** buttons instead of **Start setup**, your signed-in account can't run setup. See [Common setup issues](#common-setup-issues).

> [!NOTE]
>
> If your team already used the earlier Claude in Slack, the same steps apply and your existing app stays; see [Migrate from the earlier app](/docs/claude-tag/admins/migrate-from-earlier) for what changes.

## Pair your Slack workspace

Install the Claude app in Slack, get a pairing code from Slack, and paste it on the setup page.

**1. Add the Claude app to Slack**

**Where:** the Slack Marketplace, at [claude.com/claude-for-slack](https://claude.com/claude-for-slack).

Click **Add the Claude app** on the setup page to open the listing, then click **Add to Slack** and approve the permissions. If the app is already installed, click **Add to Slack** anyway: you reinstall over the existing app with its current permissions and keep your settings.

On Slack Enterprise Grid, installing takes two Slack actions. See [Set up Claude Tag on Enterprise Grid](/docs/claude-tag/admins/workspaces#set-up-claude-tag-on-enterprise-grid) for the steps.

**2. Send @Claude connect in any channel**

**Where:** Slack, in the workspace you just installed the app in.

Open any channel and add Claude to it with `/invite @Claude`. Then send `@Claude connect` as a new message with no other text. Claude replies in the channel with a message only you can see, containing the pairing code:

> Connect **this workspace** (Acme) to your Claude organization for billing: have a Claude **organization admin** redeem this code in Claude admin settings. The code works once and expires in 15 minutes.
>
> `workspace_a1b2c3d4e5f6a7b8c9d0e1f2a3b4c5d6`
>
> *Once connected, Claude usage in this workspace is billed to that organization.*

Only a Slack workspace admin (or Grid org admin) can run this command; anyone else gets a message naming who to ask.

If you skip the invite, Slack shows you a notice that Claude isn't in the channel, with an **Add Them** button. Click it, then send `@Claude connect` again.

**3. Paste the pairing code**

**Where:** the Claude Tag setup page at [`claude.ai/admin-settings/claude-tag`](https://claude.ai/admin-settings/claude-tag).

Paste the pairing code Claude sent into the **Paste the pairing code** field. **Connected to** followed by your workspace name appears under it when the code is accepted.

**4. Click Pair workspace**

The setup page continues to the next step that applies to your organization.

Pairing covers the whole workspace. Claude doesn't answer mentions in Slack until you finish [Launch Claude Tag](#launch-claude-tag). A mention before then gets a notice that starts "Claude isn't on in this channel yet."

After launch, people can tag Claude in any channel it has joined. To keep Claude to certain channels, see [Limit Claude Tag to specific channels](/docs/claude-tag/admins/restrict-access#limit-claude-tag-to-specific-channels).

> [accordion] If you're not the Slack workspace admin
>
> Only a Slack workspace admin can run `@Claude connect`, and in most workspaces only an admin can install the app. If that's not you, send the Slack admin the message below and have them return the pairing code:
>
> ```text wrap theme={null}
> Please install the Claude app (https://claude.com/claude-for-slack) in [workspace]. When that's done, let me know a time that works for the next part: in any channel, run /invite @Claude, then post "@Claude connect" with no other text and send me the code it returns. Pick a channel that belongs to just [workspace]. The code expires 15 minutes after Claude posts it, so I'll redeem it right away. What it can access: https://claude.com/docs/claude-tag/admins/for-slack-admins
> ```

> [accordion] If your Slack is on Enterprise Grid
>
> When a Slack Org Owner or Org Admin sends `@Claude connect`, the reply includes two codes. One begins `workspace_` and pairs only the workspace the admin sent the command in, and one begins `enterprise_` and pairs the whole Grid. Paste the `enterprise_` code. See [Pair an Enterprise Grid](/docs/claude-tag/admins/workspaces#pair-an-enterprise-grid).

## Buy usage credits

**Where:** the Claude Tag setup page at [`claude.ai/admin-settings/claude-tag`](https://claude.ai/admin-settings/claude-tag).

Claude's work in channels draws from your organization's usage balance, and this step adds credits to that balance. The setup page shows the step only when your organization is on a Team or self-serve Enterprise plan, pays by card in US dollars, and has no usage credits.

Enter an amount and click **Buy now** to charge your organization's saved payment method. To continue without buying, click **Skip**, then buy credits at [`claude.ai/admin-settings/usage`](https://claude.ai/admin-settings/usage) before your team starts tagging Claude.

## Launch Claude Tag

**Where:** the Claude Tag setup page at [`claude.ai/admin-settings/claude-tag`](https://claude.ai/admin-settings/claude-tag).

On the launch step, you add Claude to channels and turn Claude Tag on. You also set a monthly spend limit here, unless setup included the [**Buy usage credits**](#buy-usage-credits) step.

The spend limit caps how much of your organization's usage balance Claude Tag can use each month.

* **Channel work**: draws from that balance, not from individual seats
* **Direct messages (DMs)**: One-to-one DMs from members who have connected a Claude account run on the member's own claude.ai account and aren't capped by this limit. For members who haven't connected one, see [Direct messages from members without a Claude account](/docs/claude-tag/admins/restrict-access#direct-messages-from-members-without-a-claude-account).

**1. Set monthly spend limits**

If setup included the [**Buy usage credits**](#buy-usage-credits) step, the launch step has no spend limit picker. Set a limit after launch at [`claude.ai/admin-settings/usage/claude-tag`](https://claude.ai/admin-settings/usage/claude-tag).

Otherwise, choose from `$500`, `$1,000`, `$2,500`, `$5,000`, **Unlimited**, or **Custom** (a US-dollar amount up to `$1,000,000`). `$2,500` is preselected unless your organization already has a Claude Tag spend limit. Usage bills against your organization's balance up to that amount each month. See [Set a spend limit](/docs/claude-tag/admins/set-spend-limit) for what counts toward the cap, per-channel limits, and what users see when it's reached.

**2. Add Claude to your channels**

Choose which channels Claude joins when you launch.

* **If the launch step lists public channels from the workspace you paired**: select at least one. **Launch Claude Tag** stays unavailable until you do. Claude joins the channels you selected when you launch, so people can tag it there right away.
* **If the launch step shows no channel list**: launch, then run `/invite @Claude` in a channel in Slack.

To add Claude to a private channel, or to more channels later, run `/invite @Claude` in that channel.

**3. Let members know they can now tag Claude**

If you paired a whole Enterprise Grid, skip this step. The launch step doesn't show the toggle, launching doesn't send the DMs, and the admin page has no row for them.

Otherwise, the **Let members know they can now tag Claude** toggle is on by default. After launch, Claude DMs each member of the workspace to help them get started. Those DMs don't count toward your usage. Turn the toggle off to skip them.

The admin page has a matching row, **Let people know they can talk to Claude**. To send the DMs from the admin page, select **Notify members now** on that row and confirm. The row reads **Members notified** once the DMs have gone out.

**4. Click Launch Claude Tag**

Claude Tag turns on. From here on, Claude answers mentions in the workspace you paired. The setup page shows **You're set**. Click **Done** to open the Claude Tag admin page.

To stop before launching, leave the setup page. Your pairing is saved, and your choices on the launch step aren't.

## Give Claude access to your tools

After launch, Claude reaches your other tools through personal connectors and through access you give Claude itself.

* **Personal connectors**: Claude can use a member's own claude.ai connectors for that member's requests in a channel. You don't connect anything for these. See [Personal connectors in channels](/docs/claude-tag/concepts/personal-connectors) for how members approve that use.
* **Access you give Claude**: you connect a tool on the Claude Tag admin page with credentials that belong to Claude rather than to a person. Claude then works in that tool and can use it for [work it starts on its own](/docs/claude-tag/users/proactivity).

### Connect GitHub

When your organization hasn't installed the Claude GitHub App, the setup page offers a **Connect GitHub** step after you pair your workspace. To connect GitHub later, click **Skip** on that step.

Connect GitHub if your team will give Claude code work. Claude reaches GitHub through the [Claude GitHub App](/docs/claude-tag/admins/configure-github). Only an owner of your GitHub organization can install it.

[Link your GitHub organization](/docs/claude-tag/admins/configure-github#link-your-github-organization) to install the app, then [grant repositories](/docs/claude-tag/admins/configure-github#grant-repository-access).

### Create accounts for Claude's other tools

**Where:** your company's email admin console and each tool you're connecting, then the Claude Tag admin page at [`claude.ai/admin-settings/claude-tag`](https://claude.ai/admin-settings/claude-tag).

In each tool other than GitHub, Claude works through an account of its own, so you can see what it did in that tool's logs and cut off its access without touching anyone else's. You give Claude an email address, add it to each tool as a member, then sign in as Claude and create an API key. [How agent identity works](/docs/claude-tag/concepts/agent-identity) has the full model.

Work through one tool end to end before starting the next.

**1. Create an email address for Claude**

In your company's email admin console, create a new user for Claude with any address, for example `claude@yourcompany.example.com`, the same way you'd create a mailbox for a new hire. Every tool invitation and verification email for Claude lands in that inbox.

**2. Add Claude to the tool as a member**

In the tool's member or user settings, invite `claude@yourcompany.example.com` the way you'd add a new teammate. Open the invitation from Claude's inbox and finish creating the account, including a password. Give the account the narrowest role that covers the work, read-only where the tool offers it.

For a tool that offers service accounts, create one in the tool's admin settings instead of inviting the email address, scoped read-only or to the specific project.

**3. Create an API key in Claude's account**

Sign in to the tool as Claude and create the credential that tool's [connection guide](/docs/claude-tag/admins/connections/overview) names, usually an API key or personal access token from the tool's settings. Copy it. The credential belongs to Claude's account, so Claude's actions show up in the tool's audit log under Claude's name.

**4. Add the key as a connector**

Go to [**Organization settings > Claude Tag**](https://claude.ai/admin-settings/claude-tag). Under **Claude's access**, select the **Claude's connectors** tab and click **Add**. Then [add a connector](/docs/claude-tag/admins/add-connections#add-a-connection) for the tool and paste the key you created. The first credential you add for a service from the **Claude's connectors** tab is on in every workspace and channel as soon as you save it. To give it narrower reach, see [where a new connector applies](/docs/claude-tag/admins/add-connections#add-a-connection) before you save the connector.

For the next tool, start again from **Add Claude to the tool as a member**. Claude keeps the one email address for every tool.

See [Give Claude access](/docs/claude-tag/admins/add-connections) for which services to connect first and what access to give each account, and the [per-service connection guides](/docs/claude-tag/admins/connections/overview) for the credential fields per tool.

## Verify your setup

**Where:** Slack, in a channel you added Claude to at launch or any other channel of the workspace you paired.

Run the first check after you launch, then the ones that match what you connected.

### Check that Claude responds

If you didn't select this channel at launch, add Claude to it. Then mention Claude:

```text wrap theme={null}
/invite @Claude
```

```text wrap theme={null}
@Claude summarize what this channel decided this week and list any open questions
```

**Passed when:** Claude replies in a thread under your message. The reply ends with a footer naming the model and a **Configure** link.

**If not:** a notice that starts "Claude isn't on in this channel yet" means you haven't finished [Launch Claude Tag](#launch-claude-tag). No reply at all means the channel isn't covered. Go to [`claude.ai/admin-settings/claude-tag`](https://claude.ai/admin-settings/claude-tag), check that the workspace appears on the **Channels** tab under **Claude's access**, then see [Nothing responds](/docs/claude-tag/admins/troubleshooting#nothing-responds).

### Check a tool you connected

Run this check after you [connect a tool with Claude's own account](#create-accounts-for-claude%E2%80%99s-other-tools). In a new thread, ask what the channel can reach:

```text wrap theme={null}
@Claude what can you access from this channel?
```

Then ask one tool for something small that a read-only account can do. If you connected an issue tracker:

```text wrap theme={null}
@Claude pull the five most recent issues from our issue tracker and post them here
```

For a data warehouse, ask for a row count from one table. For a support tool, ask for the newest open tickets. For a document store, ask it to find a file by name.

**Passed when:** the first reply lists the tools you connected, the second comes back with data, and the request appears in that tool's audit log under Claude's account.

**If not:** when a tool is missing from the list, go to [`claude.ai/admin-settings/claude-tag`](https://claude.ai/admin-settings/claude-tag) and open the **Claude's connectors** tab under **Claude's access**. If the tool isn't there, [connect it again](/docs/claude-tag/admins/add-connections#add-a-connection). If it is, open its page and check that it applies to the channel you asked in. "I can't reach…" in a thread you started before connecting means Claude wasn't told about the new connector; start a fresh thread. Anything else, see [Access and connections](/docs/claude-tag/admins/troubleshooting#access-and-connections).

### Check GitHub

Run this check after you [connect GitHub](#connect-github). Ask about a repository you granted:

```text wrap theme={null}
@Claude list the open pull requests in your-org/your-repo and who each one is waiting on
```

**Passed when:** Claude lists the pull requests.

**If not:** see [GitHub doesn't work in this channel](/docs/claude-tag/admins/troubleshooting#github-doesn%E2%80%99t-work-in-this-channel).

For more tasks to hand Claude once the checks pass, see the [use case library](/docs/claude-tag/users/use-cases).

## After setup

After launch, you change Claude Tag from [`claude.ai/admin-settings/claude-tag`](https://claude.ai/admin-settings/claude-tag). Organization-wide settings such as **Enable Claude Tag in Slack**, **Direct messages**, and **Model** sit at the top of the page. Below them, **Claude's access** holds what Claude can reach, in five tabs:

* **Bundles**: named sets of connectors, repositories, domains, plugins, and instructions that you add to more than one place. See [bundle](/docs/claude-tag/concepts/glossary#access-bundle) in the glossary.
* **Claude's connectors**: each service Claude connects to, its credentials, and where Claude may use each one
* **Personal connectors**: what Claude holds for review when it uses members' own connectors. See [Admin controls for personal connectors](/docs/claude-tag/concepts/personal-connectors#admin-controls-for-personal-connectors).
* **Skills and plugins**: the skills and plugins Claude uses anywhere in Slack
* **Channels**: **Slack**, whose page holds the settings for every workspace and channel, then each connected workspace with its channel rules and channels

On the **Channels** tab, select **Slack** to change how Claude works everywhere, or select a workspace or channel to change it in that one place. A workspace or channel inherits what's set above it. Its own instructions and access add to what it inherits, and its own model replaces the inherited one.

| To do this | Go to | Learn more |
| :- | :- | :- |
| Change the model Claude replies with | **Model** at the top of the Claude Tag page to change the default everywhere, or **Model** on a workspace's or channel's page. | [Choose the model for a scope](/docs/claude-tag/admins/customize#choose-the-model-for-a-scope) |
| Give Claude standing instructions | **Slack instructions** on the **Slack** page for every channel, or **Channel instructions** on one channel's page for that channel only. | [Customize](/docs/claude-tag/admins/customize) |
| Connect a tool | **Add** on the **Claude's connectors** tab. | [Give Claude access](/docs/claude-tag/admins/add-connections) |
| Let Claude reach an API that has no credential | **Add > Domain** under **What's in it** on a bundle's page. | [Allow a host without a credential](/docs/claude-tag/admins/add-connections#allow-a-host-without-a-credential) |
| Let Claude open pages on a site, in an Anthropic-hosted environment | **Environment** on the **Advanced** tab of the **Slack** page or a workspace's or channel's page. | [Broad web access through the environment](/docs/claude-tag/admins/add-connections#broad-web-access-through-the-environment) |
| Grant more repositories | The **GitHub** page, which you open from the **Claude's connectors** tab. | [Configure GitHub access](/docs/claude-tag/admins/configure-github) |
| Give one channel more than the default | The channel's page, from the **Channels** tab: **Add** under **Claude's access**, then pick what to add, such as **Connector**, **Domain**, or **Bundle**. | [Configure per-channel access](/docs/claude-tag/admins/attach-to-scope) |
| Limit where Claude works or who can use it | | [Restrict where Claude operates](/docs/claude-tag/admins/restrict-access) |
| Require review of personal connector results | On the Enterprise plan, the **Personal connectors** tab under **Claude's access**. | [Admin controls for personal connectors](/docs/claude-tag/concepts/personal-connectors#admin-controls-for-personal-connectors) |
| Pair another workspace, or disconnect one | **Connected workspaces** on the **Slack** page. Disconnecting permanently deletes the workspace's Claude data. See [Data lifecycle and deletion](/docs/claude-tag/concepts/data-lifecycle). | [Manage workspaces](/docs/claude-tag/admins/workspaces) |
| Change the spend limit | [`claude.ai/admin-settings/usage/claude-tag`](https://claude.ai/admin-settings/usage/claude-tag). | [Set a spend limit](/docs/claude-tag/admins/set-spend-limit) |
| Turn Claude Tag off | The **Enable Claude Tag in Slack** switch at the top of the Claude Tag page. It also turns off direct messages. | [Turn Claude Tag on or off](/docs/claude-tag/admins/workspaces#turn-claude-tag-on-or-off-and-set-the-version-for-a-scope) |
| Bring in the first users | | [Getting started for users](/docs/claude-tag/users/getting-started) |

## Common setup issues

Every message setup can show instead of the next step, matched to its fix, is in [Setup errors](/docs/claude-tag/admins/troubleshooting#setup-errors) on the troubleshooting page.

## Related resources

* [How Claude Tag works](/docs/claude-tag/concepts/how-it-works): what happens between a mention and a reply
* [How agent identity works](/docs/claude-tag/concepts/agent-identity): why Claude gets its own accounts, and what that means for audit logs and access
* [Configure per-channel access](/docs/claude-tag/admins/attach-to-scope#how-scopes-inherit): how Slack, workspaces, and channels inherit bundles
* [Claude Tag settings map](/docs/claude-tag/concepts/settings-map): every setting, and whether admins, channel members, or users control it
* [Glossary](/docs/claude-tag/concepts/glossary): bundle, scope, session, and the other terms on this page
* [Network requirements](/docs/claude-tag/admins/network-requirements): what your services must allowlist so Claude can reach them
* [Claude Tag in production at Anthropic](https://claude.com/blog/ai-ci-cd-on-call): how Anthropic runs Claude Tag as its first responder for CI/CD failures
* [Claude Tag admin guide on Claude Academy](https://academy.claude.com/tutorials/claude-tag-admin-guide): a tutorial that covers what comes after launch, including access, spend, and a phased rollout