# Set up a skills repository Claude can update
Source: https://claude.com/docs/claude-tag/admins/skills-repo

Put your org's Claude Tag skills in a git repository with auto-sync, grant Claude write access, and Claude can open pull requests to improve its own skills from what it learns in channels.

A **skill** is a set of instructions that teaches Claude how to use a specific tool or follow a specific process (for example, which Datadog endpoints answer which questions, or your org's incident-response runbook). Claude Tag uses the same [skills format as Claude Code](https://code.claude.com/docs/en/skills). A **plugin** bundles one or more skills together.

You can upload skills one at a time in the console, but putting them in a git repository means Claude can open pull requests to improve them from what it learns working in your channels. You review the PR; once merged, every channel picks up the update.

## Set up the skills repository

**1. Create the repository**

A private or internal GitHub repository, laid out as a [Claude Code plugin marketplace](https://code.claude.com/docs/en/plugin-marketplaces): a `.claude-plugin/marketplace.json` file at the root that lists each plugin, and one folder per plugin. Each plugin bundles one or more skills. A public repository can't be selected in the next step; fork it into a private one first.

**2. Register the repository as a plugin marketplace**

For a github.com repository, the GitHub connector must be enabled for your organization. In [**Organization settings > Plugins & skills**](https://claude.ai/admin-settings/skills?tab=inventory), click **Add** and choose **Sync from GitHub**. If your organization settings list **Policy** as its own page, open **Plugins** instead, click **Add plugins**, and choose **Sync from GitHub**. Select the repository, make sure **Sync automatically** is on, and click **Create**.

When you click **Create**, and on every sync after that, the whole repository downloads as one archive by default. The archive can't be larger than 512 MiB. A repository whose archive is over that size, such as a large monorepo, is rejected even when the plugins in it are small.

If the archive is too large when you click **Create**, the dialog says the repository can't be used as a plugin marketplace, and the message below that starts with `Download too large`. Put the plugins in a smaller dedicated repository, or [upload the plugin as a zip file](#upload-a-plugin-as-a-zip-file) instead.

**3. Grant Claude write access to the repository**

At [`claude.ai/admin-settings/claude-tag`](https://claude.ai/admin-settings/claude-tag), open a [bundle](/docs/claude-tag/admins/add-connections) on the **Bundles** tab under **Claude's access**. In its **What's in it** section, select **Add**, then **Repository**, and pick the repository. The Claude GitHub App must already be linked to your GitHub organization; see [Configure GitHub access](/docs/claude-tag/admins/configure-github).

**4. Add the plugins to the bundle**

On the same bundle's page, select **Add**, then **Plugin**, and pick each plugin from your new marketplace. A plugin isn't in the bundle until you add it, and the bundle's plugins apply wherever the bundle applies; see [Choose where a bundle applies](/docs/claude-tag/admins/attach-to-scope#attach-the-bundle) and [Attach plugins](/docs/claude-tag/admins/add-connections#attach-plugins).

**You'll see:** the repository and the plugins appear in the bundle's **What's in it** table, with **Repository** or **Plugin** as each row's type.

## How updates propagate

Once the repository is set up, Claude can propose changes and they reach channels automatically after you merge:

| Stage | What happens |
| :- | :- |
| Claude works in a channel | Using the skills currently attached to that scope |
| Claude proposes an update | Opens a pull request against the skills repository, under the Claude GitHub App identity, linked back to the thread that prompted it |
| You review and merge | The PR is yours to approve, edit, or close, like any contributor's |
| The marketplace syncs | On push to the default branch, the updated plugin syncs to your organization automatically |
| New threads pick it up | The next thread in any covered channel uses the updated skill |

Claude opens the PR, and you merge it. To require a person's approval before a change reaches the default branch, see [Require a second approval on Claude's pull requests](/docs/claude-tag/admins/configure-github#require-a-second-approval-on-claude%E2%80%99s-pull-requests).

## Prompt Claude to propose updates

Claude won't open skill PRs unprompted. Ask in the channel when something it learned should stick:

```text wrap theme={null}
@Claude that worked. Open a PR to the skills repo so the Datadog skill includes that query pattern.
```

Or set a routine that sweeps a channel's corrections into proposed updates:

```text wrap theme={null}
@Claude every Friday, review what you got wrong in this channel this week and open one PR to the skills repo with the fixes.
```

## Why a repository instead of uploading skills

You can also upload individual skills in the console without a repository. The repository pattern is worth the setup because Claude can propose changes to it, every change goes through version control and code review, and you can attach the same skills to multiple bundles without uploading them again.

## Upload a plugin as a zip file

To upload instead, in [**Organization settings > Plugins & skills**](https://claude.ai/admin-settings/skills?tab=inventory), click **Add** and choose **Upload a plugin**. If your organization settings list **Policy** as its own page, open **Plugins** instead, click **Add plugins**, and choose **Upload a file**. Upload a `.zip` or `.plugin` archive of up to 200 MB. The archive has to be a [Claude Code plugin](https://code.claude.com/docs/en/plugins), laid out in one of these ways:

* A `.claude-plugin/plugin.json` manifest at the archive root, with each skill in its own folder at `skills/<name>/SKILL.md`
* The same layout inside a single top-level folder
* For a single skill, a `SKILL.md` at the top level whose frontmatter declares the plugin's components

An archive is rejected at upload if it has more than one `.claude-plugin/plugin.json`, or if its `.claude-plugin/plugin.json` isn't at the archive root or inside a single top-level folder. After upload, the plugin is in your organization's catalog but not attached anywhere. To make it available in channels, add it to a bundle with **Add**, then **Plugin**, on the bundle's page, or add it for all of Slack from the **Skills and plugins** tab under **Claude's access**; see [Attach plugins](/docs/claude-tag/admins/add-connections#attach-plugins).

## Repository context files and MCP servers

A granted repository's `CLAUDE.md` and `.claude/rules/*.md` load when Claude clones it, in the same format as Claude Code; see [What loads from a repository](/docs/claude-tag/admins/configure-github#what-loads-from-a-repository) and the [Claude Code memory docs](https://code.claude.com/docs/en/memory). A repository's `.mcp.json` is not loaded. To give Claude an MCP server, [add it as a connector](/docs/claude-tag/admins/connections/custom#add-a-custom-mcp-server), or put the `.mcp.json` in a plugin, next to its `.claude-plugin/plugin.json`, and attach the plugin, then [add the credential the server needs](/docs/claude-tag/admins/connections/custom#connect-an-mcp-server-with-a-plugin-and-a-credential). The [Claude Code plugin docs](https://code.claude.com/docs/en/plugins) cover the `.mcp.json` format.

## What belongs in the repository

| Put in the skills repo | Put in channel memory instead |
| :- | :- |
| How to call a specific API correctly | This channel's preferred output format |
| A runbook that any team would reuse | A one-off decision this channel made |
| Tool-specific gotchas (auth headers, pagination, rate limits) | Who owns what in this team |

Skills in the repository reach every channel under the scope.

## Related resources

* [Attach plugins](/docs/claude-tag/admins/add-connections#attach-plugins): how plugins and skills load into a scope
* [Configure GitHub access](/docs/claude-tag/admins/configure-github): granting Claude write access to a repository
* [What Claude Tag remembers](/docs/claude-tag/users/memory): when channel memory is the right place instead