# Troubleshoot Claude Tag setup
Source: https://claude.com/docs/claude-tag/admins/troubleshooting

Error messages from Claude Tag setup and what fixes each. Covers permission mismatches, GitHub access gaps, session start failures, and account errors.

This page covers errors you might hit setting up and administering Claude Tag: Slack app permissions, guest and shared channels, console errors, channels and threads where nothing responds, access and connections, and session starts.

> [!NOTE]
>
> For problems people can resolve on their own in a channel, like a missing reply or a thread that lost its work, see [Troubleshoot Claude Tag in channels and DMs](/docs/claude-tag/users/troubleshooting).

If someone reports that Claude can't reach a service you connected, check two things before anything else:

* The connector applies to that channel. To check, go to [`claude.ai/admin-settings/claude-tag`](https://claude.ai/admin-settings/claude-tag), open the **Channels** tab under **Claude's access**, and select the channel (or its workspace, if the channel isn't listed). The page's **Claude's access** table includes access [inherited from wider scopes](/docs/claude-tag/admins/attach-to-scope#how-scopes-inherit), and its **Inheritance** column names where each bundle, and each item outside a bundle, comes from. If the connector isn't there, add it to the channel, its workspace, or a [bundle that applies there](/docs/claude-tag/admins/attach-to-scope#attach-the-bundle).
* The test ran in a new thread; an existing thread isn't told about a connector added after it started, though the connector works there if the request names the service.

## Setup errors

What you expected to see while running [setup](/docs/claude-tag/admins/setup-overview), what appeared instead, and what to do.

| You expected | But got | Do this |
| :- | :- | :- |
| The setup page at [`claude.ai/admin-settings/claude-tag`](https://claude.ai/admin-settings/claude-tag) | A page titled **Set up Claude Tag** with **View setup guide** and **Go to chat** buttons | Your signed-in account can't run setup, and **View setup guide** leads back to this guide. On a personal account (Free, Pro, Max, or Ultra), [start a Team or Enterprise plan](https://claude.com/pricing) first. In a Team or Enterprise organization, ask an Owner to run setup. When the page shows a workspace switcher, your account also belongs to another Team or Enterprise organization; switch to it and retry. |
| A pairing code from `@Claude connect` | “Only Slack workspace admins (or Enterprise Grid org admins) can link this workspace to a Claude organization…” | The person who sent `@Claude connect` isn't a Slack workspace admin or Grid org admin. See [Only Slack workspace admins or Grid org admins can link this workspace](#only-slack-workspace-admins-or-grid-org-admins-can-link-this-workspace). |
| A pairing code | “…installation is out of date” | A Slack admin approves the update or reinstalls the app, then sends `@Claude connect` again. See [This workspace's Claude app installation is out of date](#this-workspace%E2%80%99s-claude-app-installation-is-out-of-date). |
| A pairing code | A message about guests, or about the channel being shared across workspaces | Send `@Claude connect` again in a channel with no guests that belongs to a single workspace. Match the exact message in [Guest and shared channels](#guest-and-shared-channels) for the fix that fits it. |
| The console to accept your pairing code | "Claim code is invalid, expired, or already used" | Codes are single-use and last 15 minutes. Send `@Claude connect` again and paste the fresh code right away. See [Claim code is invalid, expired, or already used](#claim-code-invalid). |
| The console to accept your pairing code | "Already connected to a different organization" | The workspace is paired to another Claude organization, often a trial org. See [Already connected to a different organization](#already-connected-to-a-different-organization). |
| Your Claude account to connect after you select **Connect Claude account** | The browser page refuses the connection, and Claude DMs you "This workspace is connected to a different Claude organization" | The Claude account belongs to a different organization than the one the workspace is paired with. Connect an account from that organization; if the browser is signed in to another Claude account, sign out at claude.ai first. See [This workspace is connected to a different Claude organization](#this-workspace-is-connected-to-a-different-claude-organization). |
| The spend limit picker on the **Launch Claude Tag** step | A **Buy usage credits** step | Your organization pays by card in US dollars and has no credits loaded. Load credits, or select **Skip** to continue without; nothing runs in channels until the balance is funded. Invoiced organizations and those billing in other currencies see the spend limit picker regardless of balance. |
| **Launch Claude Tag** to finish | "Couldn't turn on personal connectors in channels. Try again." | Launch didn't finish. Click **Launch Claude Tag** again. |
| Claude to join the channels you selected on the **Launch Claude Tag** step | "Couldn't add Claude to some channels. Add Claude from Slack instead." | Claude Tag is on, but Claude didn't join every channel you selected. Run `/invite @Claude` in each channel it's missing from. |
| A reply from Claude while you're still in setup | A notice that starts "Claude isn't on in this channel yet." | Claude Tag isn't turned on until you finish [Launch Claude Tag](/docs/claude-tag/admins/setup-overview#launch-claude-tag). Finish setup, then mention `@Claude` again. A channel that's turned off after launch gets a different notice; see [Claude is disabled in this channel](#claude-is-disabled-in-this-channel). |
| A connected tool to work in your test | “I can't reach…” | Claude isn't told about a connector added after the thread started. Ask it to use the service by name, or start a fresh thread. |
| Claude to respond in Slack | "Claude Tag has been turned off for your Claude organization…" | The **Enable Claude Tag in Slack** switch is off. An Owner turns it on at [`claude.ai/admin-settings/claude-tag`](https://claude.ai/admin-settings/claude-tag). See [the troubleshooting entry](#claude-tag-is-turned-off-for-your-organization). |
| Claude to respond in Slack | "Claude Tag is unavailable because Routines aren't enabled for your organization…" | If the **Scheduled tasks** switch is off at [**Organization settings > Capabilities**](https://claude.ai/admin-settings/capabilities#claude-code-routines), an admin turns it on, and anyone can then mention `@Claude` again. Otherwise, contact your account team. See [the troubleshooting entry](#claude-tag-is-unavailable-because-routines-are-not-enabled). |
| Claude to respond in Slack | "Claude in Slack is not available for your organization" or "Claude isn't available for organizations with restricted compliance settings." | The paired Claude organization has a restricted compliance configuration, such as Zero Data Retention (ZDR), that Claude Tag can't run under. No setting lifts the restriction; contact your account team. See [the troubleshooting entry](#restricted-compliance-settings-block-claude-tag). |
| The **Slack** page or a workspace or channel page to load | "Couldn't load Slack scopes. Reload the page to try again." | Reload the page. See [Couldn't load Slack scopes](#couldn%E2%80%99t-load-slack-scopes). |
| A reply in your test channel | "Couldn't check this channel just now" | Mention `@Claude` again. See [Couldn't check this channel just now](#couldn%E2%80%99t-check-this-channel-just-now). |
| A reply in your test channel | "Something went wrong starting a session" | Retry first. If it persists, see [the session-start entries](#something-went-wrong-starting-a-session). |

## Slack app permissions

Most errors in this section appear when Claude needs a Slack permission that wasn't part of the app when your workspace approved it. For those, the fix is a Slack workspace admin re-approving the Claude app from [Claude for Slack](https://claude.com/claude-for-slack), which grants the current permission set. Nothing else changes, and existing settings carry over.

### This workspace's Claude app installation is out of date

**What you see**

Claude replies to `@Claude connect`:

> This workspace's Claude app installation is out of date — it hasn't granted the \[permission name] permission(s). I can't create a link code until a Slack admin reinstalls the Claude app or approves its updated permissions. Once that's done, ask me to link again.

On Enterprise Grid the message names "this Slack organization's Claude app installation" and asks a Slack organization admin to reinstall the org-wide app. The org-wide reinstall works from inside one of the Grid's workspaces with **Install to entire organization**, following the steps in [Claude is silent everywhere on Enterprise Grid](#claude-is-silent-everywhere-on-enterprise-grid).

Sometimes the reply issues a code anyway, with a footnote that the install "is out of date". The reinstall steps below clear the footnote too.

**What it means**

Claude needs a Slack permission that wasn't part of the app when your workspace approved it, so the app was never granted it. Claude can't issue a link code until the updated permission set is approved.

**How to resolve**

A Slack workspace admin runs these three steps:

1. Click the **reinstalls the Claude app** link in the reply, or open [Claude for Slack](https://claude.com/claude-for-slack) and click **Add to Slack**. Don't uninstall first; this installs over the existing app, so your settings carry over.
2. Approve the consent screen Slack shows; it lists each permission being added. If Slack shows **Unapproved permissions requested** instead of completing, see [Unapproved permissions requested](#unapproved-permissions-requested).
3. Run `@Claude connect` again. If the reinstall worked, the reply contains a pairing code (the link code the original message said it couldn't create) instead of this message.

Send that pairing code to whoever runs Claude setup in the console; it expires after 15 minutes. Slack's **Manage apps** page lists the permissions the app requests, not the permissions your workspace has granted, so seeing the missing permission listed there doesn't mean it's approved. The grant happens on the consent screen. For the app's permissions in one place, see [What the Claude Slack app can access](/docs/claude-tag/admins/for-slack-admins).

### Unapproved permissions requested

**What you see**

**Unapproved permissions requested** is a message from Slack, not a Claude reply. It appears in either of two places:

* On the consent screen after **Add to Slack**, including for a workspace admin who approved the app before
* As the pending status on the Claude entry under **Settings & administration** → **Manage apps** → **App requests**, in workspaces that require admin approval for apps

**What it means**

The permissions the Claude app requests have changed since your workspace approved it, and Slack requires a fresh approval for the additions. The consent screen lists each permission being added, so you can review exactly what you're granting before approving; approval applies only to the Claude app already installed in your workspace.

**How to resolve**

A Slack workspace admin approves the Claude app's updated permissions in either place:

* In Slack, go to **Settings & administration** → **Manage apps** → **App requests** and approve the Claude request.
* Or open [Claude for Slack](https://claude.com/claude-for-slack), click **Add to Slack**, and approve the consent screen.

Both paths grant the same permissions, and neither requires uninstalling first.

If the approval worked, `@Claude connect` returns a pairing code without mentioning the installation again.

### Only Slack workspace admins or Grid org admins can link this workspace

**What you see**

Claude replies to `@Claude connect`:

> Only Slack workspace admins (or Enterprise Grid org admins) can link this workspace to a Claude organization. Please ask a workspace admin to mention me with `@Claude connect`.

**What it means**

Slack reports that the person who ran `@Claude connect` doesn't hold the workspace admin role, so no pairing code was issued. The Claude Owner role doesn't satisfy the check; it's the Slack-side role that matters.

**How to resolve**

Have a Slack workspace admin run `@Claude connect` instead. On Enterprise Grid, a Grid organization admin works too. If the fix worked, their reply contains a pairing code.

### Missing the required Slack permission (users:read)

**What you see**

Claude replies in the channel:

> Claude can't check this channel for guests because it's missing the required Slack permission (users:read). A workspace admin needs to reinstall Claude to grant it.

If the failure happens while Claude is posting a message rather than replying, there's no fixed message; Claude describes the problem in its own words, and the underlying error it relays reads "message not delivered: Claude can't check this channel for guests because the Slack app is missing a permission (users:read); a workspace admin must reinstall Claude to grant it."

**What it means**

The **How should Claude work in channels with guests** setting is set to **Restrict** or **Channel only** for this channel's [scope](/docs/claude-tag/concepts/glossary#scope), so Claude checks the channel for guests before replying, and this install predates the `users:read` permission that check needs.

**How to resolve**

Re-approve the app from [Claude for Slack](https://claude.com/claude-for-slack). Don't uninstall first; the re-approval installs over the existing app. If the fix worked, a mention in the affected channel gets a reply instead of the permission message.

### The audit log shows Claude joining channels no one invited it to

**What you see**

Slack's audit log shows Claude joining a channel with no inviter recorded, and no one in the workspace remembers adding it.

**What it means**

Claude joined the channel through one of these paths:

* A member selected **Add to channel** on a channel Claude suggested in a direct message. Claude's welcome message, the introduction it posts when a member first opens a direct message with it, suggests a few public channels, each with an **Add to channel** button.
* A member selected **Approve and post** on a message Claude drafted in a direct message for a public channel it wasn't a member of. When the member approves, Claude posts the message in the channel the member named and joins it. [What Claude can do in other channels](/docs/claude-tag/concepts/how-it-works#what-claude-can-do-in-other-channels) covers the flow.
* The channel's name matches an [auto-join channel pattern](/docs/claude-tag/admins/restrict-access#block-or-auto-join-channels-by-name) an admin set, and Claude joined the public channel.

Claude performs that join with its own `channels:join` permission, so Slack's audit log records the join as the Claude app and shows no inviter; the member's selection is not visible in Slack's log. Outside these paths, Claude doesn't join a channel unprompted. [What the Claude Slack app can access](/docs/claude-tag/admins/for-slack-admins) covers how members add it.

**How to resolve**

Nothing is misconfigured. If an auto-join pattern brought Claude in, review the auto-join patterns on the **Advanced** tab of the workspace's page or of the **Slack** page. If Claude shouldn't be in the channel, remove it with `/remove @Claude`, or [turn the scope's **Enable Claude Tag in this channel** switch off](/docs/claude-tag/admins/restrict-access#quiet-or-remove-claude-tag) so it stops responding there even if it's added again. If the **Slack** page has a single [**Respond in channels** switch](/docs/claude-tag/admins/workspaces#turn-claude-tag-on-or-off-on-the-team-plan) instead of per-channel switches, remove Claude and add a [blocked channel pattern](/docs/claude-tag/admins/restrict-access#block-or-auto-join-channels-by-name) for the channel's name. If you want every join in the audit log attributed to a person, ask members to add Claude with `/invite @Claude` rather than the buttons; Slack records an invite as the inviting member's action.

## Guest and shared channels

Claude checks a channel for guests and for sharing across workspaces before it replies there. The messages those checks post look alike, but most are refusals and one is a notice on a reply Claude goes on to give. Match the exact message text before changing anything; each message has a different cause and a different fix.

A channel created at the Enterprise Grid organization level rather than inside a single workspace counts as shared across workspaces even when it appears in only one workspace's sidebar, so a channel can hit the shared-channel messages below despite looking like an ordinary single-workspace channel.

### Claude doesn't respond in channels that include guests

**What you see**

Claude replies in the channel:

> Claude doesn't respond in channels that include guests. You can remove the guests from this channel (Channel details -> Members -> filter by "guests"), or a claude.ai organization owner can allow it in Claude Tag settings under Advanced -> "Allow Claude to work in channels with guests".

In the message, the setting it names is labeled **How should Claude work in channels with guests** in the admin console, and "Claude Tag settings" is a link to the admin page where the guest setting described below lives. The role it names is a claude.ai organization owner, not a Slack admin.

**What it means**

The channel includes at least one Slack guest account, and **How should Claude work in channels with guests** is set to **Restrict** for this channel's scope. **Restrict** is the default.

**How to resolve**

Either fix works:

* Remove the guests from the channel, or move the conversation to a channel with no guests; this changes no settings, so no other channel is affected.
* Change **How should Claude work in channels with guests** for the scope covering this channel. Go to [`claude.ai/admin-settings/claude-tag`](https://claude.ai/admin-settings/claude-tag), open the **Channels** tab under **Claude's access**, select the channel, its workspace, or **Slack**, and open the page's **Advanced** tab. **Channel only** restores replies with [channel-only access](/docs/claude-tag/admins/restrict-access#how-channel-only-works). **Full access** restores replies with the scope's full access, and only an organization Owner can choose it. See [restrict guest channels](/docs/claude-tag/admins/restrict-access#restrict-guest-channels) for what each value exposes.

Either value applies to every guest channel that scope covers. To limit the change to one channel, set the value on the channel's own page.

Claude can't search the workspace from a channel that includes guests, even under **Full access**. Removing the guests restores search as well.

If the fix worked, a mention in the channel gets a reply.

### Couldn't check this channel just now

**What you see**

Claude replies in the channel:

> Couldn't check this channel just now. Please try again in a moment.

**What it means**

Claude couldn't complete its check for guests in this channel; either the guest-policy lookup or the Slack membership check briefly failed, so Claude declined this reply rather than risk posting where a guest might see it. This isn't a configuration error.

**How to resolve**

1. Mention Claude again; the retry usually clears it.
2. If one channel hits this repeatedly, the membership check may be failing on an unusually large channel. If you set the **How should Claude work in channels with guests** setting to **Full access** on the channel's page, Claude skips the guest check in every channel that scope covers, so this message usually stops. Weigh [what Full access exposes](#claude-doesn%E2%80%99t-respond-in-channels-that-include-guests) first.

### This channel is shared across multiple workspaces

**What you see**

Claude replies in the channel:

> This channel is shared across multiple workspaces, and Claude can't verify whether it includes guests, so Claude can't respond here.

When the reason Claude can't verify the membership is that the channel is shared with a workspace in your Enterprise Grid where the Claude app isn't installed, the reply reads instead:

> This channel is shared with a workspace Claude hasn't been added to, so Claude can't check the channel for guests and can't respond here. A Slack org admin can add Claude to that workspace.

The same check also refuses requests made from another conversation, such as asking Claude to post a message in the channel, with a message ending "shared across multiple workspaces and Claude can't verify whether it includes guests".

**What it means**

This message comes from the guest check, not from workspace sharing. The **How should Claude work in channels with guests** setting is set to **Restrict** for this channel's scope, and the channel's membership can't be verified, most often because the channel is shared across an Enterprise Grid organization, so Claude declines.

**How to resolve**

The fix depends on which reply Claude posted:

* If the reply says the channel is shared with a workspace Claude hasn't been added to, have a Slack org admin [add the Claude app to that workspace](/docs/claude-tag/admins/workspaces#set-up-claude-tag-on-enterprise-grid). Once every workspace sharing the channel has the app, the membership check can run.
* Otherwise, use a channel that belongs to a single workspace.

Setting the scope's guest setting to **Full access** removes the guest check that posts this message, but a Grid-shared channel still doesn't behave like a single-workspace one:

* When its workspaces connect to different Claude organizations, Claude posts the refusal in [This channel is shared among several Claude workspaces](#this-channel-is-shared-among-several-claude-workspaces) instead of replying.
* When they all share your one Claude organization and **Respond in all channels** is on, Claude replies with only your organization's default access and settings, described in [This channel is open to more than one Slack workspace](#this-channel-is-open-to-more-than-one-slack-workspace).

### This channel is shared among several Claude workspaces

**What you see**

Claude replies in the channel:

> This channel is shared among several Claude workspaces, so Claude cannot respond here.

The reply appears only when someone mentions Claude directly, or addresses it in a thread it already joined. Other messages in the channel get no reply at all.

**What it means**

The channel is shared across more than one Slack workspace in your Enterprise Grid, and those workspaces are paired to different Claude organizations. No single organization's settings cover the channel, so Claude declines regardless of the guest policy or any scope setting. Claude also declines when it can't confirm that the workspaces share one Claude organization.

A workspace that isn't paired to any Claude organization is a different case, covered in [Channels shared with an unpaired workspace](/docs/claude-tag/admins/restrict-access#channels-shared-with-an-unpaired-workspace).

Two similar messages come from different situations. [This channel is shared across multiple workspaces](#this-channel-is-shared-across-multiple-workspaces) is the guest case, and [This channel is open to more than one Slack workspace](#this-channel-is-open-to-more-than-one-slack-workspace) is the notice Claude posts on a reply that uses your organization's default settings.

**How to resolve**

Move the conversation to a channel that belongs to a single workspace, or to a DM.

### This channel is open to more than one Slack workspace

**What you see**

Claude posts a notice in the thread, then answers the request:

> This channel is open to more than one Slack workspace, so Claude uses your organization's default settings here, not workspace- or channel-specific ones. A Claude organization owner can change the defaults in [Claude Tag settings](https://claude.ai/admin-settings/claude-tag).

**What it means**

The channel is shared across more than one Slack workspace, and every one of those workspaces belongs to your Claude organization. Claude works there, but only with the access and settings on your [**Slack** page](/docs/claude-tag/admins/attach-to-scope), which apply in every workspace. Bundles, access, instructions, and memory added to a workspace or to this channel don't apply.

Claude posts the notice about once a month in each such channel, not on every reply, so replies there run under the same defaults even when no notice accompanies them.

**How to resolve**

Nothing is broken. To use a channel's own repositories, connectors, or instructions, work in a channel that belongs to a single workspace, or add what the channel needs on the **Slack** page. In a single-workspace channel, requests use that channel's own configuration and the notice doesn't appear.

The notice also appears in a [channel shared with an unpaired workspace](/docs/claude-tag/admins/restrict-access#channels-shared-with-an-unpaired-workspace), where people from that workspace may be able to use Claude under your organization.

### Claude isn't available in channels shared across your Enterprise Grid

**What you see**

You ask Claude to do something that involves a channel shared across your Enterprise Grid, and Claude declines. Claude writes the refusal in its own words, so the wording you see may differ. It can give this reason:

> Claude isn't available in channels shared across your Enterprise Grid

**What it means**

The request needed Claude to act in a channel that's shared across more than one workspace in your Enterprise Grid. The reply appears in whichever conversation you made the request; the entries above cover the replies Claude posts in the shared channel itself.

Claude can't write to the channel from a conversation outside it, even if every workspace in the channel belongs to your one Claude organization and Claude answers direct mentions there.

**How to resolve**

Point the request at a channel that belongs to a single workspace, or move the conversation to one.

### This channel is now shared across multiple workspaces

**What you see**

Claude posts in the thread:

> This channel is now shared across multiple workspaces, so this thread's earlier session can't continue here. Please @-mention me in a new thread.

**What it means**

The channel became shared after this thread's session started, so the session is still bound to one workspace's configuration and can't continue in front of every workspace that now sees the channel.

**How to resolve**

Mention Claude in a new thread; new threads start under the channel's current sharing.

### Claude can't work with you in this conversation

**What you see**

In a channel shared across workspaces in your Enterprise Grid, a person mentions Claude and gets a notice only they can see:

> Claude can't work with you in this conversation: it couldn't confirm that your Slack workspace belongs to the Claude organization this conversation uses. If your workspace should have access, ask its admin to check which Claude organization it is connected to.

When Claude couldn't finish checking the sender's workspace, the notice reads instead:

> Claude couldn't check your Slack workspace right now. Please try again in a moment. If this keeps happening, ask an admin of your workspace.

**What it means**

In a channel shared across workspaces in your Grid, Claude [checks which workspaces the sender belongs to](/docs/claude-tag/admins/restrict-access#channels-shared-with-an-unpaired-workspace) before it acts on a request. A person's home workspace is the one Slack lists as the workspace on their account. Each of these causes can produce the "Claude can't work with you" notice:

* The sender's home workspace is paired to a different Claude organization.
* The sender isn't in any of your paired workspaces, and another Claude organization is paired to a workspace in the Grid.
* The sender isn't in any of your paired workspaces, and Slack doesn't report a home workspace for them.

**How to resolve**

* **"Claude can't work with you", with no other Claude organization paired in the Grid.** Add the sender to a workspace paired to your Claude organization, or [pair their workspace](/docs/claude-tag/admins/workspaces#pair-another-workspace) to your organization.
* **"Claude can't work with you", with another Claude organization paired in the Grid.** Add the sender to a workspace paired to your Claude organization, and use a channel that belongs to that workspace alone.
* **"Claude couldn't check your Slack workspace".** Have the sender try again. If the notice repeats and the app isn't installed for the entire Slack organization, have a Slack Org Owner or Org Admin [install it across the Grid](/docs/claude-tag/admins/workspaces#install-the-app-across-the-grid).

If the fix worked, the sender's next mention doesn't get the notice.

## Console errors

### Couldn't load Slack scopes

**What you see**

A banner on the **Slack** page or on a workspace or channel page, each of which you open from the **Channels** tab under **Claude's access** at [`claude.ai/admin-settings/claude-tag`](https://claude.ai/admin-settings/claude-tag), reads:

> Couldn't load Slack scopes. Reload the page to try again.

The same failure on the **Claude's access** tabs themselves reads "Couldn't load Claude's access. Try again." with a **Retry** button.

**What it means**

The request that loads your scope list from Claude's backend failed; it isn't a Slack permissions problem, and your configuration is intact.

**How to resolve**

1. Reload the page, or select **Retry**. If it worked, the page's settings or the tab's list render. That's the usual outcome.
2. If the banner persists across reloads, check [`status.anthropic.com`](https://status.anthropic.com) for an active incident and try again in a few minutes.
3. If it continues with no incident posted, contact [Anthropic support](https://support.claude.com) with the time it occurred.

### Already connected to a different organization

**What you see**

You paste a pairing code on the setup page and the console rejects it, saying the workspace is already connected to a different organization.

**What it means**

A Slack workspace can pair with only one Claude organization at a time, and this one is already paired elsewhere. If your company has more than one Claude organization, the existing pairing is often in a test or trial org.

**How to resolve**

1. Find the Claude organization that holds the pairing. Check any other organizations your company has.
2. Have an Owner in that organization [disconnect the workspace](/docs/claude-tag/admins/workspaces#revoke-a-pairing) under **Connected workspaces** on their **Slack** page.
3. Send `@Claude connect` again for a fresh code and redeem it here.

> [!WARNING]
>
> Disconnecting deletes the workspace's Claude data, including its memory, channel configurations, sessions, and the routines set up in its channels. The deletion can't be undone. See [Data lifecycle and deletion](/docs/claude-tag/concepts/data-lifecycle) for the full list of what's deleted.

### This workspace is connected to a different Claude organization

**What you see**

You select **Connect Claude account** and sign in, but the browser page refuses the connection and names the organization mismatch. Claude also DMs you:

> **This workspace is connected to a different Claude organization**
>
> Sign in with an account from that organization and click **Connect Claude account** again. To use your organization here instead, ask a Slack workspace admin.
>
> Signed in to a different Claude account in your browser? Sign out at claude.ai first, then click **Connect Claude account**.

If the workspace is covered by an [Enterprise Grid pairing](/docs/claude-tag/admins/workspaces#pair-an-enterprise-grid) rather than paired on its own, the DM is instead titled **This workspace isn't set up for your Claude organization yet** and adds that a Slack admin of the workspace can run `@Claude connect` to pair that one workspace with your organization.

**What it means**

The Claude account you signed in with belongs to a different Claude organization than the one this Slack workspace is paired with, so Claude refused the connection and left nothing connected. The connect flow uses whichever Claude account your browser is already signed in to, which may not be the account you meant to connect.

If instead the console rejected a workspace pairing code during setup, see [Already connected to a different organization](#already-connected-to-a-different-organization) rather than this entry.

**How to resolve**

Connect a Claude account that belongs to the organization your Slack workspace is paired with:

1. If your browser is signed in to a different Claude account, sign out at [claude.ai](https://claude.ai).
2. DM `@Claude`.
3. Select **Connect Claude account**.
4. Sign in with an account from the paired organization.

### Claim code is invalid, expired, or already used

**What you see**

You paste a pairing code on the setup page and the console says the claim code is invalid, expired, or already used.

**What it means**

Pairing codes are single-use and expire 15 minutes after Claude posts them. The code was redeemed already, timed out, or came from a different workspace. On Enterprise Grid, a Grid org admin's reply includes two codes: a workspace code (starting with `workspace_`) and a Grid-wide code (starting with `enterprise_`).

**How to resolve**

Ask the Slack admin to send `@Claude connect` again and paste the fresh code right away. Reinstalling the app is not required.

### You don't have permission to change this setting

**What you see**

You change a Claude Tag setting at [`claude.ai/admin-settings/claude-tag`](https://claude.ai/admin-settings/claude-tag), or on the **Admin** tab of a channel's [Configure page](/docs/claude-tag/users/good-habits#configure-claude-for-a-channel), and an error message appears:

> You don't have permission to change this setting. Your previous setting is unchanged.

**What it means**

Your role lets you open the Claude Tag settings but doesn't include permission to change this one. Some settings, such as **Channels Claude can search**, need an Owner of your Claude organization even when your role includes the **Claude Tag Admin** permission.

**How to resolve**

Ask an Owner of your Claude organization to make the change. To check which settings need an Owner before you ask, see [Delegate Claude Tag administration](/docs/claude-tag/admins/restrict-access#delegate-claude-tag-administration).

## Nothing responds

Most of the silence problems in this section span a whole workspace or channel and come down to the app's authorization or configuration. If Claude stays silent in one thread but answers everywhere else, a setting isn't the cause. Either Claude's session for that thread is stuck, or the thread is muted. See [Claude went silent in one thread, but responds elsewhere](#claude-went-silent-in-one-thread-but-responds-elsewhere).

### Claude went silent in one thread, but responds elsewhere

**What you see**

In one thread, a working indicator appeared under a request and no reply followed, while Claude kept answering normally in other channels and threads.

**What it means**

First check the thread for either of two notices from Claude:

* A notice that begins `:mute: Claude is muted in this thread` means the thread is muted and the session isn't stuck. Selecting the thumbs-down button under one of Claude's replies mutes the thread and posts that notice.
* A notice that ends `stopped Claude's response in this thread. Mention @Claude to pick up again.` means someone selected **Stop** on the working indicator. The session is intact, and a mention continues it.

To bring Claude back to a muted thread, send `@Claude !unmute` in the thread or @-mention Claude there, as [Thumbs-down button and muting](/docs/claude-tag/users/commands#thumbs-down-button-and-muting) describes.

Without either notice, the session behind that thread is stuck: it hasn't replied and hasn't posted an error. Because Claude responds everywhere else, the problem is confined to that one session, and none of the workspace-level fixes in the entries below apply.

**How to resolve**

Have someone in the thread send [`@Claude !restart`](/docs/claude-tag/users/commands#restart-a-stuck-or-wrong-context-session). The command archives the stuck session and starts a fresh one that rereads the thread, so a follow-up message in the same thread gets an answer. Starting a new thread and restating the request also works.

> [!WARNING]
>
> Restarting abandons whatever the session was midway through, and there's no way to resume it. A silent session may still be working through a long task, so treat `!restart` as a last resort.

If the same request stalls again on the fresh session, send [feedback](/docs/claude-tag/users/commands#send-feedback) from that thread so Anthropic can investigate.

### Claude is silent everywhere in the workspace

**What you see**

Mentions get no reaction and no reply in every channel and DM in the workspace, and nothing was changed on the Claude side.

**What it means**

Slack can revoke the Claude app's authorization for a workspace without any admin action and with no change on the Claude side.

On Enterprise Grid, the organization-level install can lose its authorization the same way, and then every workspace in the Grid goes silent. See [Claude is silent everywhere on Enterprise Grid](#claude-is-silent-everywhere-on-enterprise-grid).

**How to resolve**

Reinstall the Claude app over the existing install to restore the lost authorization. Don't uninstall first, because uninstalling [deletes the workspace's Claude data](/docs/claude-tag/concepts/data-lifecycle#actions-in-slack).

1. As a Slack workspace admin, open [Claude for Slack](https://claude.com/claude-for-slack) and select **Add to Slack**.
2. Approve the consent screen Slack shows. If Slack shows **Unapproved permissions requested** instead of finishing the install, see [Unapproved permissions requested](#unapproved-permissions-requested).
3. Mention `@Claude` anywhere in the workspace. If the reinstall worked, the mention gets a reaction and a reply. A reply that says the workspace isn't set up means the workspace needs to be paired with your Claude organization again; see [This workspace isn't set up for Claude Tag yet](#this-workspace-isn%E2%80%99t-set-up-for-claude-tag-yet).

### Claude is silent everywhere on Enterprise Grid

**What you see**

Mentions get no reaction and no reply in every channel and DM across the Grid, and nothing was changed on the Claude side.

**What it means**

On Enterprise Grid, the Claude app's organization-level authorization can be revoked on Slack's side without anything changing in Claude. When it is, Claude never receives the mentions at all.

**How to resolve**

Reinstall over the existing app. Don't uninstall first; installing over the top is what carries your existing settings over.

1. As a Slack org owner or org admin, sign into one of the Grid's workspaces, not the organization-level admin page. The install option only appears from inside a workspace.
2. Open [Claude for Slack](https://claude.com/claude-for-slack), select **Add to Slack**, and choose **Install to entire organization**.
3. Mention `@Claude` anywhere. If the reinstall worked, the mention gets a reaction and a reply. The pairing survives the reinstall, so a normal reply means you're done. A reply that says the workspace isn't set up means the pairing needs to be redone; see [This workspace isn't set up for Claude Tag yet](#this-workspace-isn%E2%80%99t-set-up-for-claude-tag-yet).

### DMs never respond on Enterprise Grid

**What you see**

Channels in the paired workspace work normally, but some users' direct messages with Claude answer with a redirect to setup instructions, even after their account connects.

**What it means**

On Enterprise Grid, one-to-one direct messages follow each user's home workspace, not the workspace you paired. A user homed in a Grid workspace the pairing doesn't cover gets the setup redirect in DMs.

**How to resolve**

Pair the whole Grid rather than one workspace. When a Grid Org Owner or Org Admin sends `@Claude connect`, the reply includes two codes; redeem the one starting with `enterprise_` (not the `workspace_` one) in the pairing step. See [Pair on Enterprise Grid](/docs/claude-tag/admins/workspaces#pair-an-enterprise-grid).

### This workspace isn't set up for Claude Tag yet

**What you see**

Claude replies to a mention or a direct message:

> This workspace isn't set up for Claude Tag yet. A workspace admin can run `@Claude connect`, or set it up here.

The reply varies with the sender: someone who isn't a Slack workspace admin is told to ask a Slack workspace admin to run `@Claude connect`, without the settings link. In a channel shared across workspaces in an Enterprise Grid where none of the sharing workspaces is paired yet, the reply reads "None of the Slack workspaces this channel is shared with is set up for Claude Tag yet. A workspace admin can set one up here."

**What it means**

The Slack workspace hasn't been paired with a Claude organization on a [Team or Enterprise plan](/docs/claude-tag/overview#plans-that-include-claude-tag), or, for the shared-channel form, none of the workspaces sharing the channel has.

**How to resolve**

Run [the pairing flow](/docs/claude-tag/admins/setup-overview#pair-your-slack-workspace). If the fix worked, a mention in the workspace gets a reply. For direct messages on Enterprise Grid, see [DMs never respond on Enterprise Grid](#dms-never-respond-on-enterprise-grid).

### The legacy Claude in Slack bot is retired effective October 5, 2026

**What you see**

Claude replies to a mention in a channel with a notice that begins ":warning: The legacy Claude in Slack bot is retired effective October 5, 2026 and no longer responds in channels." and doesn't do what it was asked.

**What it means**

The workspace is paired with your Claude organization, but the channel's or workspace's **Claude Tag version** is set to **Legacy (disabled)**.

**How to resolve**

Check the **Claude Tag version** on the **Advanced** tab of the channel's page, then of its workspace's page, at [`claude.ai/admin-settings/claude-tag`](https://claude.ai/admin-settings/claude-tag), and set it to **New**. **Inherit** works only when the workspace, or the **Slack** page above it, is set to **New**. See [Migrate from the earlier Claude in Slack](/docs/claude-tag/admins/migrate-from-earlier). The next mention in the channel gets a reply from Claude.

### Claude Tag is turned off for your organization

**What you see**

Claude replies to a mention:

> Claude Tag has been turned off for your Claude organization (the one this Slack workspace is connected to). A Claude admin for that organization can turn it back on in Claude admin settings.

The same reply appears on every surface: channel mentions, DMs, and `@Claude connect`. In a DM, the parenthetical instead names the organization your connected claude.ai account belongs to, because that's the organization whose setting failed the check.

**What it means**

The **Enable Claude Tag in Slack** switch is off in admin settings, or your organization isn't enabled for Claude Tag. The switch that matters is the one in the Claude organization the reply's parenthetical points to.

An Owner may find that the switch can't be turned on, and that hovering over it shows "Your organization's policy doesn't allow changing this setting." In that case, a compliance configuration on your Claude organization is blocking Claude Tag, and an Owner can't turn it on, even though the reply says an admin can. [Plan and organization requirements](/docs/claude-tag/admins/healthcare#plan-and-organization-requirements), on the healthcare organizations page, lists the configurations under which Claude Tag isn't available.

**How to resolve**

If the switch can't be turned on, start at step 2. When the workspace is already paired to the intended organization, ask your account team about creating a separate Claude organization without that configuration, and connect your Slack workspace to it instead.

1. An Owner turns on the **Enable Claude Tag in Slack** switch at [`claude.ai/admin-settings/claude-tag`](https://claude.ai/admin-settings/claude-tag). If the switch was the problem, a mention in Slack now gets a normal reply.
2. If the message persists, check which Claude organization the workspace is paired to. If your company has more than one (a trial organization alongside the main one, for example), an Owner in the wrong organization can [revoke the pairing](/docs/claude-tag/admins/workspaces#revoke-a-pairing) so you can pair the workspace to the right one.
3. If the right organization has the switch on and the message persists, contact your account team to confirm Claude Tag is enabled for it.

> [!WARNING]
>
> Revoking the pairing deletes the workspace's Claude data, including its memory, channel configurations, sessions, and the routines set up in its channels. The deletion can't be undone. See [Data lifecycle and deletion](/docs/claude-tag/concepts/data-lifecycle) for the full list of what's deleted.

### Claude Tag is unavailable because Routines are not enabled

**What you see**

Claude replies to a mention or a DM:

> Claude Tag is unavailable because Routines aren't enabled for your organization. Admins can manage Routines at claude.ai → Admin settings → Capabilities → Remote sessions.

When Claude can't check the setting in the moment, the reply reads "Couldn't verify your organization's settings right now. Please try again in a moment." instead.

**What it means**

Either the **Scheduled tasks** switch is off for your organization, or a restriction on your organization blocks Claude Tag. The reply calls scheduled tasks Routines. Anyone who mentions Claude in a channel or DMs it gets this reply, and Claude does no work. The "Couldn't verify" reply means the check couldn't complete rather than that scheduled tasks are off.

**How to resolve**

An admin goes to [**Organization settings > Capabilities**](https://claude.ai/admin-settings/capabilities#claude-code-routines) and, if the **Scheduled tasks** switch is off, turns it on. Then mention Claude again; a normal reply means the setting took effect. If the switch is already on, can't be changed, or doesn't clear the reply, contact your account team. For the "Couldn't verify" reply, wait a moment and mention Claude again.

### Restricted compliance settings block Claude Tag

**What you see**

Claude replies to a mention in a channel:

> Claude isn't available for organizations with restricted compliance settings.

In a DM with Claude, on the Claude app's **Home** tab, and in Slack's assistant panel, the message reads instead:

> Claude in Slack is not available for your organization

In a DM and in the assistant panel, that message is shown only to you and isn't kept in the conversation, while the **Home** tab continues to show it.

Other Claude Tag actions in the same organization return similar messages that end with "not available for organizations with restricted compliance settings."

**What it means**

Your Claude organization has a restricted compliance configuration, such as Zero Data Retention (ZDR). Claude Tag retains channel memory and session transcripts, so it isn't available to organizations under that configuration; see [what Claude Tag retains](/docs/claude-tag/concepts/security-and-data).

**How to resolve**

1. In a channel, the message is about the organization the workspace is paired to. Check which Claude organization that is. If your company has more than one, such as a trial organization alongside the main one, the workspace may be paired to the wrong one; an Owner in that organization can [revoke the pairing](/docs/claude-tag/admins/workspaces#revoke-a-pairing) so you can pair the workspace to the right one.
2. In a DM or on Claude's Home tab, the message is about the organization your own Claude account is connected to. If you also belong to a Claude organization without a restricted compliance configuration, click **Disconnect** on Claude's Home tab, then reconnect with that organization active.
3. If the organization in question is the intended one, no setting lifts the restriction; Claude Tag isn't available to organizations under it. Contact your account team with questions about your organization's compliance configuration.

### Claude is disabled in this channel

**What you see**

Claude replies in the channel:

> Claude is disabled in this channel. Your admin can re-enable it here.

Only the first sentence is fixed. A sender who isn't a Slack workspace admin is told to ask their Claude workspace owner to re-enable it, with a link to the Claude Tag product page instead of admin settings.

In a channel shared across workspaces in your Enterprise Grid, you can instead see a notice that starts "Claude is off in channels shared across your Slack workspaces".

**What it means**

This channel's **Enable Claude Tag in this channel** switch is off, either set on the channel's page itself or inherited from its workspace, or from the **Slack** page, whose **Respond in all channels** switch is off. If the **Slack** page has a single [**Respond in channels** switch](/docs/claude-tag/admins/workspaces#turn-claude-tag-on-or-off-on-the-team-plan) instead of per-channel switches, "Claude is disabled in this channel" means that switch is off, or the channel's workspace is switched off on its own. The notice about channels shared across your Slack workspaces means **Respond in all channels** is off.

**How to resolve**

An Owner or a [Claude Tag admin](/docs/claude-tag/admins/restrict-access#delegate-claude-tag-administration) turns the channel back on:

1. Open [`claude.ai/admin-settings/claude-tag`](https://claude.ai/admin-settings/claude-tag).
2. Under **Claude's access**, open the **Channels** tab and select the channel.
3. On the **General** tab, turn on the **Enable Claude Tag in this channel** switch.

For the notice about channels shared across your Slack workspaces, select the **Slack** row in step 2 and turn on **Respond in all channels** in step 3. Turning on a channel's own switch won't clear that notice.

If the switch is inherited from the **Slack** page, you can instead select the **Slack** row on the **Channels** tab and turn on **Respond in all channels** at the top of its **General** tab. That also turns Claude back on in every other channel that inherits the switch from the **Slack** page.

If the **Slack** page has a single [**Respond in channels** switch](/docs/claude-tag/admins/workspaces#turn-claude-tag-on-or-off-on-the-team-plan) instead of per-channel switches, select the **Slack** row on the **Channels** tab and check that **Respond in channels** is on. If the fix worked, a mention in the channel gets a reply.

## Access and connections

Access and connection errors usually mean Claude responded but couldn't reach a connected service, a repository, or a capability the sender's seat doesn't include. A channel still set to **Legacy (disabled)** gets [a notice or no reply](/docs/claude-tag/admins/restrict-access#migrate-from-the-earlier-claude-in-slack) rather than an access error.

### Claude says a host isn't allowed or it can't reach the internet

**What you see**

Claude in a channel says a host isn't allowed, a network request was blocked, or it can't fetch a page, even though the request was ordinary HTTP.

**What it means**

A channel session's outbound network access is deny-by-default. For requests that go through [Agent Proxy](/docs/claude-tag/concepts/agent-identity#agent-proxy), a host is reachable when one of these allows it:

* A connector or an [allowed domain](/docs/claude-tag/admins/add-connections#allow-a-host-without-a-credential) that applies to the channel
* The network access setting of the environment the scope's sessions run on

Agent Proxy blocks anything else. For commands Claude runs in the sandbox, a [blocked domain](/docs/claude-tag/admins/add-connections#block-a-domain) can refuse a request to a host that's otherwise allowed.

Web search is separate and works regardless, so Claude can answer from search while being unable to fetch the same page. Enabling web search in claude.ai admin settings doesn't open network access for channels. See [Web search vs. network requests](/docs/claude-tag/concepts/agent-identity#web-search-vs-network-requests).

In an Anthropic-hosted environment, the message "blocked by the network egress proxy" comes from Claude's built-in [fetch tool](/docs/claude-tag/concepts/agent-identity#web-search-vs-network-requests), and a domain entry or a connector doesn't clear it.

> [!NOTE]
>
> For sessions behind a [self-hosted Agent Proxy](/docs/claude-tag/concepts/security-and-data#what-a-self-hosted-agent-proxy-sends-to-anthropic), see [Troubleshoot the self-hosted Agent Proxy](https://code.claude.com/docs/en/self-hosted-agent-proxy-troubleshooting#troubleshoot-the-self-hosted-agent-proxy).

**How to resolve**

* For a page that Claude's fetch tool can't reach in an Anthropic-hosted environment, give the channel an [environment that allows the host](/docs/claude-tag/admins/add-connections#broad-web-access-through-the-environment).
* For specific hosts that a command such as `curl` calls through Agent Proxy, [add each one as a domain](/docs/claude-tag/admins/add-connections#add-a-domain) that applies to the channel. For example, use **Add > Domain** on the page of a bundle that applies there. A credential-bearing service belongs in a connector instead.
* For broad access, pin an organization-scoped environment whose network access level is Full access in the **Environment** setting on the **Advanced** tab of the channel's, workspace's, or **Slack** page; see [the environment entry below](#channel-sessions-use-the-wrong-environment-or-can%E2%80%99t-find-one).
* For a command's request to a host that's already allowed, check the bundles that apply to the channel for a [blocked domain](/docs/claude-tag/admins/add-connections#block-a-domain). On the bundle's page, find the entry with the **Blocked** badge under **What's in it** and select **Edit** or **Remove** from its menu.

Test in a new thread. If the fix worked, the fetch that failed succeeds there.

### Claude started blocking actions that used to run, such as API calls from routines

**What you see**

Members report that in channel threads and [routine](/docs/claude-tag/users/proactivity) runs, Claude says a permission check blocked an action, and the blocked actions are ones it carried out before, such as calling an external API.

**What it means**

Channel sessions and routines run in [auto mode](https://code.claude.com/docs/en/permission-modes#eliminate-prompts-with-auto-mode), where Claude's permission checker reviews each action and can stop it. The checker runs on Claude Sonnet 5, even when the sessions and routines themselves run on a different model.

On the Enterprise plan, an admin can turn a model off for the whole organization, and while Claude Sonnet 5 is off, the checker blocks actions it would otherwise allow. Actions that an [auto mode allow rule](/docs/claude-tag/admins/customize#auto-mode-allow-rules) names still run. For the setting and the models it affects, see [Models your organization allows](/docs/claude-tag/admins/customize#models-your-organization-allows).

**How to resolve**

An Owner or Admin turns Claude Sonnet 5 back on under **Model access** on the [**Models**](https://claude.ai/admin-settings/models) page. If members use [personal connectors](/docs/claude-tag/concepts/personal-connectors#admin-controls-for-personal-connectors) in channels, turn Claude Opus 5 on there too. Sessions and routines keep running on the models you chose for them, and auto mode allow rules you already added can stay.

A routine picks up the change on its next run. If the fix worked, the next run of a routine that was blocked completes the API calls the checker was blocking.

### A connection works in one channel but not another

**What you see**

Claude uses a connected service without trouble in one channel, and in another channel says it has no access to the same service.

**What it means**

Access is applied per place. The working channel gets the connector from its own page, its workspace, or a bundle that applies there; the failing one likely doesn't.

**How to resolve**

Apply the connector to the failing channel. Open the connector's page from the **Claude's connectors** tab under **Claude's access**. Under **Assign access**, pick the credential in the **Access** column of the channel's workspace, or select **Add place** to add the channel, then select **Save changes**. See [Add a connector](/docs/claude-tag/admins/add-connections#add-a-connection). If a bundle holds the connector, add the channel to that bundle's **Where it applies** list instead. You can also move the work to a channel the connector already covers. Test in a new thread, or ask Claude to use the service by name in the existing one. If the fix worked, asking `@Claude what can you access from this channel?` in a new thread lists the service.

### GitHub doesn't work in this channel

**What you see**

In the channel, Claude says it has no GitHub access or can't find a repository.

**What it means**

The cause is a repository that isn't granted to the channel, a stale thread, or a repository the GitHub App installation doesn't cover.

**How to resolve**

Go through these checks in order; the same checks, in the same order, apply when GitHub worked in a channel and then stopped.

1. **The repository granted to this channel**: open the channel from the **Channels** tab under **Claude's access** and check that the repository is in its **Claude's access** table, whether added on the channel's page, inherited from its workspace or the **Slack** page, or held by a bundle that applies there. [Grant repository access](/docs/claude-tag/admins/configure-github#grant-repository-access) covers granting it, and [Attach the bundle to a scope](/docs/claude-tag/admins/attach-to-scope) covers how access inherits. Granting makes the repository available to clone, but the code doesn't enter a session until a request names it.
2. **A fresh thread**: a new thread picks up every configuration change, so test in one before checking anything further. If the repository is granted, asking Claude to read a file from it works in a new thread.
3. **The GitHub App installation covers the repository**: if Claude reports a repository isn't available, isn't configured, or returned a 403, check the installation, since the app's repository selection is upstream of the grant in Claude. At [`claude.ai/admin-settings/source-control`](https://claude.ai/admin-settings/source-control), the organization that owns the repository should show **Connected** in the **GitHub** section. If its row shows a **Needs permissions** status instead, the install is waiting on a GitHub organization owner. Click **Review permissions** to approve it on github.com. If you aren't a GitHub organization owner, click the **Not the GitHub owner? Send instructions** link on that page. In the dialog that opens, click **Copy message** to copy a request you can send to someone who is. If the organization isn't listed at all, install the app with the **Add organization** button beside the **GitHub** heading (it reads **Connect** until a GitHub account is connected); [Link your GitHub organization](/docs/claude-tag/admins/configure-github#link-your-github-organization) covers both.

For GitHub Enterprise Server repositories, confirm [the GHE host is registered](/docs/claude-tag/admins/configure-github#github-enterprise-server) instead. The github.com App install doesn't cover them.

### I hit an authentication error and couldn't finish this turn

**What you see**

Claude posts in the thread:

> I hit an authentication error and couldn't finish this turn. This can be temporary (for example a GitHub rate limit) — mention me to retry in a few minutes. If it keeps happening, this session may lack access to a repository it needs, or its credentials or integration may need to be reconnected.

**What it means**

Claude's own request failed an authentication check partway through the turn, so it stopped, keeping the work done so far. The cause is usually temporary, such as a GitHub rate limit on the session's requests, and a retry a few minutes later clears it. When the message repeats, the session likely can't reach a repository it needs.

This message doesn't point at a service you connected. When a connected service's credential fails, Claude reports that as a tool error inside its reply, not with this notice. A DM sender whose seat doesn't qualify for DMs gets [Your Claude account is connected, but it doesn't have access in this organization](#your-claude-account-is-connected-but-it-doesn%E2%80%99t-have-access-in-this-organization) instead.

**How to resolve**

Have the requester mention Claude in the same thread after a few minutes; the session picks up where it stopped. If the message repeats on every retry, check the repository access for that channel with the steps in [GitHub doesn't work in this channel](#github-doesn%E2%80%99t-work-in-this-channel), then start a new thread. If access checks out and the message still recurs, contact [Anthropic support](https://support.claude.com) with the channel and the time it happened.

### Your Claude account is connected, but it doesn't have access in this organization

**What you see**

Claude replies in the DM:

> Your Claude account is connected, but it doesn't have access in this organization yet, usually because it needs a seat that includes Claude Code. A Claude admin can add one in your organization's settings. Once they do, mention me here and I'll pick this back up.

**What it means**

One-to-one DMs run on the user's own claude.ai account and need a qualifying seat, which this user doesn't have. To qualify, the user needs either a seat that includes Claude Code or, on the Enterprise plan, Cowork access on a **Standard** seat or a usage-based **Chat** seat. Mentioning `@Claude` in a channel doesn't depend on the sender's seat.

**How to resolve**

Assign the user a qualifying seat on the **Members** page at [`claude.ai/admin-settings/members`](https://claude.ai/admin-settings/members), then have them mention Claude in the same DM thread. If the fix worked, the DM gets a reply instead of this message.

## Session start errors

Session start errors appear before any work begins. Some are transient and clear on retry; the rest point to capacity or environment configuration.

### Still waiting for available capacity

**What you see**

Claude posts in the thread:

> Still waiting for available capacity — your request is queued and will start automatically. Replies in this thread are picked up automatically.

**What it means**

The session was created and is still waiting for compute to run it. Why it waits differs between Anthropic-hosted and self-hosted [environments](/docs/claude-tag/admins/customize#configure-the-environment-for-a-scope).

On an Anthropic-hosted environment, capacity is temporarily busy or the session is taking longer than usual to start, and the session normally starts on its own. If it never starts, Claude posts the [Session failed to start](#session-failed-to-start-the-session-container-never-connected) message instead.

On a [self-hosted environment](https://code.claude.com/docs/en/self-hosted-environments), no runner has claimed the session yet. The session waits in the environment's queue until a runner claims it.

**How to resolve**

On an Anthropic-hosted environment, wait; no action is needed.

On a self-hosted environment, use [Troubleshooting](https://code.claude.com/docs/en/self-hosted-environments-deploy#troubleshooting) in the self-hosted environments guide to find out why no runner is claiming the session. The queued session starts once a runner claims it.

Either way, users should reply in the same thread if they have more to add, since starting a new thread only queues a second session behind the first.

### Session failed to start: the session container never connected

**What you see**

Claude posts in the thread:

> Session failed to start: the session container never connected — please try again

**What it means**

The session's compute container didn't come up in time. This is transient.

**How to resolve**

Mention Claude in the same thread to retry. If the retry worked, the session starts and Claude begins the task.

### Something went wrong starting a session

**What you see**

Claude posts in the thread:

> Something went wrong starting a session. Try again in a moment.

When Claude can name the cause, it posts one of these instead:

| Message | Cause |
| - | - |
| "That message didn't get through to Claude." | Requests arrived faster than Claude accepts them at that moment; wait a few seconds, then mention Claude again |
| A message naming a specific repository that isn't available or isn't configured | The repository isn't granted for this channel; see [GitHub doesn't work in this channel](#github-doesn%E2%80%99t-work-in-this-channel) |
| "That environment or repo isn't configured for Claude Code. Check claude.ai/code and try again." | The scope's pinned environment isn't set up; see [Channel sessions use the wrong environment](#channel-sessions-use-the-wrong-environment-or-can%E2%80%99t-find-one) |
| "Claude is having trouble starting sessions right now. Try again in a minute." | The service that runs sessions is briefly unavailable; retry |
| "You don't have permission to start a session here." | A permission check refused to start the session; when Claude knows which check failed, the message names it |
| "Session failed to start: the environment's setup script exited with an error. Fix the setup script in your environment settings, then mention Claude in this thread to retry." | The setup script of the [environment the scope uses](/docs/claude-tag/admins/customize#configure-the-environment-for-a-scope) exited with an error; every session in that scope runs the same script at start, so fix the script, then mention Claude in the thread |

**What it means**

This is the catch-all for session-start failures that don't map to a more specific message, so the cause varies. It's usually transient.

**How to resolve**

Mention Claude again in the same thread before changing any configuration; the retry usually clears it. If a specific message from the table above appears instead, follow its row.

### Channel sessions use the wrong environment, or can't find one

**What you see**

Sessions in a channel start on an environment you didn't expect, or session starts fail with the environment message from the table above.

**What it means**

Sessions run on the environment or runner pool set on the nearest scope or by a matching [channel rule](/docs/claude-tag/admins/attach-to-scope#set-the-environment-for-channels-by-name), or on the organization's default environment when none is set. [Which environment a channel's sessions use](/docs/claude-tag/admins/customize#which-environment-a-channel%E2%80%99s-sessions-use) has the order, and [Configure the environment for a scope](/docs/claude-tag/admins/customize#configure-the-environment-for-a-scope) covers the picker. The picker only lists environments scoped to the organization.

**How to resolve**

If the environment you want isn't in the picker, create it as an [organization-shared environment](https://code.claude.com/docs/en/cloud-environments#organization-shared-environments) from the **Cloud environments** page in [admin settings](https://claude.ai/admin-settings), then pin it on the scope. Don't create it at [`claude.ai/code`](https://claude.ai/code): environments you create there belong to your individual account, so they never appear in the picker. If the fix worked, a new thread's session runs on the pinned environment. See the [glossary entry on environments](/docs/claude-tag/concepts/glossary#environment).

If a channel rule sets the environment, the line under **Environment** on the channel's page names the rule. Slack Connect channels and channels with channel-only access [don't use it](/docs/claude-tag/admins/attach-to-scope#which-sessions-use-an-environment-set-by-name). For any other channel, open that rule from the **Channels** tab. When its page warns that the environment no longer exists or is limited to some members, choose another environment or **Inherit**.

## Related resources

* [Setup overview](/docs/claude-tag/admins/setup-overview): re-walk the setup steps if the failure points to one you skipped
* [User troubleshooting](/docs/claude-tag/users/troubleshooting): for problems people hit in channels
* [Give feedback](https://support.claude.com): when it's a bug, not a configuration issue