# Manage workspaces and versions
Source: https://claude.com/docs/claude-tag/admins/workspaces

Connect more Slack workspaces or an Enterprise Grid to Claude Tag, choose which Claude Tag version each channel uses, and disconnect a workspace.

This page covers managing Slack workspace pairings after initial setup: adding more workspaces, installing the app and pairing across a Slack Enterprise Grid, choosing which Claude Tag version each one runs, turning Claude on or off on the Team plan, and disconnecting a workspace.

A workspace pairing links one Slack workspace (or Enterprise Grid) to your Claude organization so `@Claude` can run there. Your first pairing was created during [setup](/docs/claude-tag/admins/setup-overview). To add more, you must be an Owner in your Claude organization, and a Workspace Admin (or Grid Org Admin) in the Slack workspace you're adding.

## Pair another workspace

You can connect multiple Slack workspaces to one Claude organization.

A Slack workspace or Enterprise Grid pairs with one Claude organization at a time.

To move a pairing to a different Claude organization, an Owner in the organization that currently holds it must [disconnect it](#revoke-a-pairing) first. Until then, Claude Tag refuses the new pairing as [already connected to a different organization](/docs/claude-tag/admins/troubleshooting#already-connected-to-a-different-organization). Once the pairing moves, changes the previous organization's admins make in their settings no longer reach that workspace.

If your company has more than one Claude organization (a subsidiary with its own, for example), agree on which one holds the pairing before connecting.

**1. Open the pairing dialog**

Go to [**Claude's access > Channels > Slack**](https://claude.ai/admin-settings/claude-tag/channels/slack). On the **General** tab, under **Connected workspaces**, click **Connect new**.

**2. Get a pairing code from Slack**

In any channel of the new workspace, send `@Claude connect` with no other text, as a new top-level message or in a thread where Claude isn't already working, then paste the code Claude sends you into the dialog.

Pick a channel that belongs to just the new workspace. Claude can decline to reply in [guest and shared channels](/docs/claude-tag/admins/troubleshooting#guest-and-shared-channels).

**3. Finish the dialog and launch**

Once the code is accepted, click **Next**, work through the dialog's remaining steps, and click **Launch Claude** on the last one.

> [!NOTE]
>
> If your organization used the earlier Claude in Slack app, the new workspace is added alongside your existing one, not in place of it.

**You'll see:** the new workspace in the **Connected workspaces** list with the status **Active**, and as a row on the **Channels** tab.

## Set up Claude Tag on Enterprise Grid

On Slack Enterprise Grid, installing the Claude app takes two Slack actions instead of one. A Slack Org Owner or Org Admin installs the app once for the entire Slack organization, then adds the installed app to each workspace where people will use Claude. After that, an Owner in your Claude organization pairs the whole Grid with a single Grid-wide pairing code.

### Install the app across the Grid

**1. Sign in to a workspace in the Grid**

As a Slack Org Owner or Org Admin, sign in to one of the Grid's workspaces rather than the Slack organization admin dashboard. Slack offers **Install to entire organization** only when you start from inside a workspace.

**2. Install to the entire organization**

On the [Claude for Slack](https://claude.com/claude-for-slack) listing, select **Add to Slack > Install to entire organization**.

If some workspaces in the Grid already installed the app on their own, leave those installations in place and choose **Install to entire organization** anyway. Don't uninstall first, because uninstalling the app from a workspace [deletes that workspace's Claude data](/docs/claude-tag/concepts/data-lifecycle#actions-in-slack).

**3. Add the app to each workspace**

From the Slack organization admin dashboard, add the Claude app to each workspace where people will use Claude. Each workspace still needs the app added before people there can invite and mention `@Claude`.

### Pair an Enterprise Grid

To get the Grid's pairing codes, a Slack Org Owner or Org Admin sends `@Claude connect`, with no other text, in a channel of any workspace in the Grid. Claude's reply includes two codes, one beginning `enterprise_` and one beginning `workspace_`. The `enterprise_` code pairs every workspace in the Grid that isn't already paired on its own. The `workspace_` code pairs only the workspace where `@Claude connect` was sent.

Paste the `enterprise_` code in one of these places:

* **During setup:** paste the code into the **Paste the pairing code** field on the [setup page](/docs/claude-tag/admins/setup-overview#pair-your-slack-workspace)
* **After setup:** click **Connect new** under **Connected workspaces** on the **Slack** page, as in [Pair another workspace](#pair-another-workspace), and paste the code into the dialog. If a workspace you've already paired belongs to a Grid you haven't paired, the list also has an **Enterprise Grid** row with the status **Not connected**, and **Connect** on that row opens the same dialog.

> [!NOTE]
>
> Leave the workspaces you've already paired connected while you pair the Grid. They stay paired and keep their Claude data.

**You'll see:** the Grid in the **Connected workspaces** list with **Enterprise Grid** and **Active** in the **Status** column.

Claude answers a one-to-one direct message according to the pairing of the sender's home workspace, so only the Grid-wide pairing covers DMs from every workspace in the Grid.

To move the Grid-wide pairing to a different Claude organization, an Owner in the Claude organization that holds it disconnects the Grid first. Disconnecting deletes the Claude-side data listed under [Revoke a pairing](#revoke-a-pairing) for every workspace the Grid-wide pairing covered. Messages Claude already posted stay in Slack.

### Who can use Claude when one workspace in a Grid is paired

Pairing one workspace with its [`workspace_` code](#pair-an-enterprise-grid) decides which Claude organization's settings and billing apply in that workspace's channels. By default, these people in the Grid can use Claude under your organization:

* **Members of the paired workspace.** They can use Claude in channels that belong to that workspace alone, with or without a Claude account. That includes people who also belong to other workspaces in the Grid.
* **People from unpaired workspaces.** They can reach Claude in a channel shared with your workspace, under the conditions in [Channels shared with an unpaired workspace](/docs/claude-tag/admins/restrict-access#channels-shared-with-an-unpaired-workspace).

To limit Claude to people in your Claude organization, [restrict who can use Claude](/docs/claude-tag/admins/restrict-access#restrict-who-can-use-claude).

## Turn Claude Tag on or off and set the version for a scope

Each workspace and channel has its own page with two controls: an enable switch that turns Claude on or off there, and a **Claude Tag version** setting. On the Team plan, a [single switch on the **Slack** page](#turn-claude-tag-on-or-off-on-the-team-plan) replaces them. To open a workspace's or channel's page, go to [`claude.ai/admin-settings/claude-tag`](https://claude.ai/admin-settings/claude-tag), open the **Channels** tab under **Claude's access**, and select the workspace or channel. To find a channel, search for it by name.

The enable switch, **Enable Claude Tag in this workspace** or **Enable Claude Tag in this channel**, sits at the top of the page's **General** tab. While the switch is off, Claude doesn't respond to @-mentions there. One-to-one direct messages from members who have connected a Claude account are unaffected. Turning the switch on routes the workspace or channel to **New**. To make it follow its parent again, click **Use inherited setting** under the switch.

The **Claude Tag version** setting is on the page's **Advanced** tab and is unavailable while Claude Tag is off there. Choosing **Inherit** clears the workspace's or channel's own setting entirely, so it also follows its parent for on or off.

| Label | Effect |
| :- | :- |
| **New** | Claude Tag. Bundles, skills, and custom instructions apply |
| **Legacy (disabled)** | The earlier per-user Claude in Slack. In channels a mention gets [a notice or no reply](/docs/claude-tag/admins/restrict-access#migrate-from-the-earlier-claude-in-slack) instead of an answer. The option is listed only on a scope that's still set to it on its own page; see [Migrate from the earlier app](/docs/claude-tag/admins/migrate-from-earlier) |
| **Inherit** | Use the parent's value. Not shown on the **Slack** page |

Turning off **Respond in all channels** doesn't stop Claude in a workspace or channel whose own enable switch is on. On the Enterprise plan, launching setup for a single workspace turns on that workspace's enable switch, so Claude keeps responding in that workspace. The switch is at the top of the **General** tab on the **Slack** page, which sets the default for every workspace and channel. Direct messages from members who have connected a Claude account are unaffected.

Switching a workspace or channel between **New** and **Inherit** is reversible; see [Migrate from the earlier app](/docs/claude-tag/admins/migrate-from-earlier).

### What each Claude Tag switch turns off

Each of these switches turns Claude off in a different part of Slack. To stop only direct messages, see [Allow or disable direct messages](/docs/claude-tag/admins/restrict-access#allow-or-disable-direct-messages).

| Switch | Where it is | When it's off |
| :- | :- | :- |
| **Enable Claude Tag in Slack** | The top of [Claude Tag admin settings](https://claude.ai/admin-settings/claude-tag) | Claude is off in every channel and in direct messages |
| **Respond in all channels** | The top of the **General** tab on the [**Slack** page](https://claude.ai/admin-settings/claude-tag/channels/slack) | Claude is off in channels, except where the channel's or its workspace's own enable switch is on |
| **Respond in channels** | The same place as **Respond in all channels**, [on the Team plan](#turn-claude-tag-on-or-off-on-the-team-plan) | Claude is off in the channels of every connected workspace |
| **Enable Claude Tag in this workspace** | The top of the **General** tab on the workspace's page | Claude is off in that workspace's channels, except a channel whose own enable switch is on |
| **Enable Claude Tag in this channel** | The top of the **General** tab on the channel's page | Claude is off in that channel |

For a channel shared across workspaces in an Enterprise Grid, see [Limit Claude in a channel shared across workspaces](/docs/claude-tag/admins/restrict-access#limit-claude-in-a-channel-shared-across-workspaces).

## Turn Claude Tag on or off on the Team plan

On the [Team plan](https://claude.com/pricing), one switch turns Claude on or off in the channels of every connected Slack workspace: **Respond in channels**, at the top of the **General** tab at [**Claude's access > Channels > Slack**](https://claude.ai/admin-settings/claude-tag/channels/slack). The switch doesn't override a workspace that was turned off on its own.

On the Enterprise plan, and in a Team organization whose Slack configuration can't be expressed as one on-or-off choice, the **Slack** page shows **Respond in all channels** instead, and each workspace and channel page has its own enable switch and **Claude Tag version** setting. A Team organization gets those controls when any of these is true:

* The **Slack** page, a workspace, or a channel is set to **Legacy (disabled)**
* A workspace or channel is set to **New** on its own page
* A channel is switched off on its own page
* A bundle or connector is added directly to a channel

For those controls, see [Turn Claude Tag on or off and set the version for a scope](#turn-claude-tag-on-or-off-and-set-the-version-for-a-scope).

### Turn Claude off in channels

Turn off **Respond in channels** on the **Slack** page. An @-mention in any channel gets "Claude is disabled in this channel" while the switch is off. One-to-one direct messages from members who have connected a Claude account keep working. To stop those too, go to [`claude.ai/admin-settings/claude-tag`](https://claude.ai/admin-settings/claude-tag), click **Edit** on the **Direct messages** row, and turn off [**Allow direct messages**](/docs/claude-tag/admins/restrict-access#allow-or-disable-direct-messages). For members who haven't connected an account, see [Stop direct messages from members without a Claude account](/docs/claude-tag/admins/restrict-access#stop-direct-messages-from-members-without-a-claude-account).

### Turn Claude back on

Turn on **Respond in channels** on the **Slack** page. Everything you set on the **Slack** page and on each workspace's and channel's page, such as [bundles](/docs/claude-tag/admins/attach-to-scope) and [custom instructions](/docs/claude-tag/admins/attach-to-scope#add-custom-instructions), applies again. A workspace that was turned off on its own stays off, along with its channels.

### Turn Claude off for the whole organization

Go to [`claude.ai/admin-settings/claude-tag`](https://claude.ai/admin-settings/claude-tag) and turn off the **Enable Claude Tag in Slack** switch at the top of the page. That switch turns off direct messages too.

### Keep Claude out of specific channels

The switch has no per-channel setting. Add [blocked channel patterns](/docs/claude-tag/admins/restrict-access#block-or-auto-join-channels-by-name) for the channels instead.

### Notices that settings aren't applied

When a workspace's or channel's page shows a notice that its settings aren't applied, nothing you set there is lost.

| Notice | What to do |
| :- | :- |
| "These settings aren't applied while Claude Tag is disabled. They're saved and will take effect once it's enabled." | Turn on **Respond in channels** on the **Slack** page |
| "These settings aren't applied while Claude Tag is turned off for this workspace or channel; the org-wide Enable Claude Tag setting doesn't override that. They're saved and will take effect once it's turned back on." | The workspace, or the channel's workspace, was turned off on its own, and the switch doesn't override that. While you have the single switch, the admin page has no control for that workspace setting |
| "These settings aren’t applied while Claude Tag setup is incomplete for this workspace or channel." | Select the **Resume** *workspace* **setup** button beside the notice and finish that workspace's setup. On a channel's page, the button's label names the channel's workspace |

## Revoke a pairing

Go to [**Claude's access > Channels > Slack**](https://claude.ai/admin-settings/claude-tag/channels/slack). Under **Connected workspaces** on the **General** tab, click **Disconnect** on the workspace's row, type the workspace's name to confirm, and click **Disconnect**. While **Enable Claude Tag in Slack** is off, the same list appears under **Claude Tag in Slack** in Claude Tag admin settings.

Claude stops responding in that workspace's channels immediately, and your organization is no longer billed for Claude usage there. One-to-one direct messages from members who have connected a Claude account run on the member's own account, so they keep working until the deletion below removes the member's account link. A member who reconnects their account afterward can use direct messages again while the app stays installed.

> [!WARNING]
>
> When you disconnect a workspace, Anthropic deletes its Claude data:
>
> * The workspace's sessions and their transcripts, including members' direct-message conversations with Claude in that workspace
> * Its channel, workspace, and direct-message memory
> * The routines set up in its channels, and the artifacts published from them
> * Its scopes, with their instructions and bundle bindings
> * The links between members' Slack and Claude accounts
>
> Deletion starts as soon as you confirm and runs to completion in the background. This can't be undone. Routines a person set up in a one-to-one direct message with Claude belong to that person's account and keep running.

Bundles belong to your organization, not to a workspace, so they stay available to add to other workspaces and channels; only their bindings to the deleted workspace and its channels go.

After you disconnect, the workspace leaves the **Connected workspaces** list. If it was your only connected workspace, the top of Claude Tag admin settings shows that it was disconnected from Slack, with a **Reconnect** button. **Reconnect** reopens the pairing dialog, where you redeem a fresh code from `@Claude connect`.

The Slack app stays installed, so a workspace admin can pair the workspace again by sending `@Claude connect` in it, to the same Claude organization or a different one. If you intend the data to be deleted, wait a few minutes before pairing the workspace to the same organization again, because a new pairing that arrives while the deletion is still starting can cancel it. Once the deletion has run, the new pairing starts without the deleted data. Uninstalling the app from the workspace in Slack deletes the same data, whether or not you disconnected first, with [an exception on Enterprise Grid](/docs/claude-tag/concepts/data-lifecycle#actions-in-slack); see [Quiet or remove Claude Tag](/docs/claude-tag/admins/restrict-access#quiet-or-remove-claude-tag).

## Related resources

* [Data lifecycle and deletion](/docs/claude-tag/concepts/data-lifecycle): what disconnecting deletes, what it keeps, and what other actions do to Claude-side data
* [Migrate from the earlier app](/docs/claude-tag/admins/migrate-from-earlier): the upgrade path and what changes for existing users
* [Pair your Slack workspace](/docs/claude-tag/admins/setup-overview#pair-your-slack-workspace): the first pairing, with the Slack-admin handoff